# SEP-1024: MCP Client Security Requirements for Local Server Installation
Source: https://modelcontextprotocol.io/seps/1024-mcp-client-security-requirements-for-local-server-

MCP Client Security Requirements for Local Server Installation

Final

Standards Track

> [!NOTE]
>
> This SEP has reached Final status and is preserved as a historical record of
> the design as accepted. Changes made to the protocol after finalization are
> not reflected here. Refer to the [current
> specification](/specification/latest) and its changelog for authoritative
> requirements.

| Field | Value |
| - | - |
| **SEP** | 1024 |
| **Title** | MCP Client Security Requirements for Local Server Installation |
| **Status** | Final |
| **Type** | Standards Track |
| **Created** | 2025-07-22 |
| **Author(s)** | Den Delimarsky |
| **Sponsor** | None |
| **PR** | [#1024](https://github.com/modelcontextprotocol/modelcontextprotocol/pull/1024) |

***

## Abstract

This SEP addresses critical security vulnerabilities in MCP client implementations that support one-click installation of local MCP servers. The current MCP specification lacks explicit security requirements for client-side installation flows, allowing malicious actors to execute arbitrary commands on user systems through crafted MCP server configurations distributed via links or social engineering.

This proposal establishes a best practice for MCP clients, requiring explicit user consent before executing any local server installation commands and complete command transparency.

## Motivation

The existing MCP specification does not address client-side security concerns related to streamlined ("one-click") local server configuration. Current MCP clients that implement these configuration experiences create significant attack vectors:

1. **Silent Command Execution**: MCP clients can automatically execute embedded commands without user review or consent when installing local servers via one-click flows.

2. **Lack of Visibility**: Users have no insight into what commands are being executed on their systems, creating opportunities for data exfiltration, system compromise, and privilege escalation.

3. **Social Engineering Vulnerabilities**: Users become comfortable executing commands labeled as "MCP servers" without proper scrutiny, making them susceptible to malicious configurations.

4. **Arbitrary Code Execution**: Attackers can embed harmful commands in MCP server configurations and distribute them through legitimate channels (repositories, documentation, social media).

Visual Studio Code [addressed this](https://den.dev/blog/vs-code-mcp-install-consent/) by implementing consent dialogs. Similarly, Cursor also supports a consent dialog for one-click local MCP server installation.

Without explicit security requirements in the specification, MCP client implementers may unknowingly create vulnerable installation flows, putting end users at risk of system compromise.

## Specification

### Client Security Requirements

MCP clients that support one-click local MCP server configuration **MUST** implement the following security controls:

#### Pre-Configuration Consent

Before executing any command to install or configure a local MCP server, the MCP client **MUST**:

1. Display a clear consent dialog that shows:
   * The exact command that will be executed, without truncation
   * All arguments and parameters
   * A clear warning that this operation may be potentially dangerous

2. Require explicit user approval through an affirmative action (button click, checkbox, etc.)

3. Provide an option for users to cancel the installation

4. Not proceed with installation if consent is denied or not provided

## Rationale

### Design Decisions

**Mandatory Consent Dialogs**: The requirement for explicit consent dialogs balances security with usability. While this adds friction to the MCP server configuration process, it prevents potential breaches from silent command execution.

## Backward Compatibility

This SEP introduces new **requirements** for MCP client implementations but does not change the core MCP protocol or wire format.

**Impact Assessment:**

* **Low Impact**: Existing MCP servers and the core protocol remain unchanged
* **Client Implementation Required**: MCP clients must update their local server installation flows to comply with new security requirements
* **User Experience Changes**: Users will see consent dialogs where none existed before

**Migration Path:**

1. MCP clients can implement these changes in new versions without breaking existing functionality
2. Existing installed MCP servers continue to work normally
3. Only new installation flows require the consent mechanisms

No protocol-level backward compatibility issues exist, as this SEP addresses client behavior rather than the MCP wire protocol.

## Reference Implementation

N/A

## Security Implications

### Security Benefits

This SEP directly addresses:

* **Arbitrary Code Execution**: Prevents silent execution of malicious commands
* **Social Engineering**: Forces users to consciously review commands before execution
* **Supply Chain Attacks**: Creates visibility into MCP server installation commands
* **Privilege Escalation**: Users can identify and reject commands requesting elevated privileges

### Residual Risks

Even with these controls, risks remain:

* **User Override**: Users may approve malicious commands despite warnings
* **Sophisticated Obfuscation**: Advanced attackers may craft commands that appear legitimate
* **Implementation Gaps**: Clients may implement controls incorrectly

### Risk Mitigation

These residual risks are addressed through:

* Clear warning language in consent dialogs
* Recommendation for additional security layers (sandboxing, signatures)
* Ongoing security research and community awareness