# SEP-1034: Support default values for all primitive types in elicitation schemas
Source: https://modelcontextprotocol.io/seps/1034--support-default-values-for-all-primitive-types-in

Support default values for all primitive types in elicitation schemas

Final

Standards Track

> [!NOTE]
>
> This SEP has reached Final status and is preserved as a historical record of
> the design as accepted. Changes made to the protocol after finalization are
> not reflected here. Refer to the [current
> specification](/specification/latest) and its changelog for authoritative
> requirements.

| Field | Value |
| - | - |
| **SEP** | 1034 |
| **Title** | Support default values for all primitive types in elicitation schemas |
| **Status** | Final |
| **Type** | Standards Track |
| **Created** | 2025-07-22 |
| **Author(s)** | Tapan Chugh (chugh.tapan[@gmail](https://github.com/gmail).com) |
| **Sponsor** | None |
| **PR** | [#1034](https://github.com/modelcontextprotocol/modelcontextprotocol/pull/1034) |

***

## Abstract

This SEP recommends adding support for default values to all primitive types in the MCP elicitation schema (StringSchema, NumberSchema, and EnumSchema), extending the existing support that only covers BooleanSchema.

## Motivation

Elicitations in MCP offer a way to mitigate complex API designs: tools can request information on-demand rather than resorting to convoluted parameter handling. The challenge however is that users must manually enter obvious information that could be pre-populated for more natural interactions. Currently, only `BooleanSchema` supports default values in elicitation requests. This limitation prevents servers from providing sensible defaults for text inputs, numbers, and enum selections leading to more user overhead.

### Real-World Example

Consider implementing an email reply function. Without elicitation, the tool becomes unwieldy:

```python theme={null}
def reply_to_email_thread(
    thread_id: str,
    content: str,
    recipient_list: List[str] = [],
    cc_list: List[str] = []
) -> None:
    # Ambiguity: Does empty list mean "no recipients" or "use defaults"?
    # Complex logic needed to handle different combinations
```

With elicitation, the tool signature itself can be much simpler

```python theme={null}
def reply_to_email_thread(
    thread_id: str,
    content: Optional[str] = ""
) -> None:
    # Code can lookup the participants from the original thread
    # and prepare an elicitation request with the defaults setup
```

```typescript theme={null}
const response = await client.request("elicitation/create", {
  message: "Configure email reply",
  requestedSchema: {
    type: "object",
    properties: {
      recipients: {
        type: "string",
        title: "Recipients",
        default: "alice@company.com, bob@company.com"  // Pre-filled
      },
      cc: {
        type: "string",
        title: "CC",
        default: "john@company.com"  // Pre-filled
      },
      content: {
        type: "string",
        title: "Message"
        default: "" // If provided in the tool above
      }
    }
  }
});
```

### Implementation

A working implementation demonstrating clients require minimal changes to display defaults (\~10 lines of code):

* Implementation PR: [https://github.com/chughtapan/fast-agent/pull/2](https://github.com/chughtapan/fast-agent/pull/2)
* A demo with the above email reply workflow: [https://asciinema.org/a/X7aQZjT2B5jVwn9dJ9sqQVkOM](https://asciinema.org/a/X7aQZjT2B5jVwn9dJ9sqQVkOM)

## Specification

### Schema Changes

Extend the elicitation primitive schemas to include optional default values:

```typescript theme={null}
export interface StringSchema {
  type: "string";
  title?: string;
  description?: string;
  minLength?: number;
  maxLength?: number;
  format?: "email" | "uri" | "date" | "date-time";
  default?: string; // NEW
}

export interface NumberSchema {
  type: "number" | "integer";
  title?: string;
  description?: string;
  minimum?: number;
  maximum?: number;
  default?: number; // NEW
}

export interface EnumSchema {
  type: "string";
  title?: string;
  description?: string;
  enum: string[];
  enumNames?: string[];
  default?: string; // NEW - must be one of enum values
}

// BooleanSchema already has default?: boolean
```

### Behavior

1. The `default` field is optional, maintaining full backward compatibility
2. Default values must match the schema type
3. For EnumSchema, the default must be one of the valid enum values
4. Clients that support defaults SHOULD pre-populate form fields. Clients that don't support defaults MAY ignore the field entirely.

## Rationale

1. The high-level rationale is to follow the precedent set by BooleanSchema rather than creating new mechanisms.
2. Making defaults optional ensures backward compatibility.
3. This maintains the high-level intuition of keeping the client implementation simple.

### Alternatives Considered

1. **Server-side Templates**: Servers could maintain templates separately, but this adds complexity
2. **New Request Type**: A separate request type for forms with defaults would fragment the API
3. **Required Defaults**: Making defaults required would break existing implementations

## Backwards Compatibility

This change is fully backward compatible with no breaking changes. Clients that don't understand defaults will ignore them, and existing elicitation requests continue to work unchanged. Clients can adopt default support at their own pace

## Security Implications

No new security concerns:

1. **No Sensitive Data**: The existing guidance against requesting sensitive information still applies
2. **Client Control**: Clients retain full control over what data is sent to servers
3. **User Visibility**: Default values are visible to users who can modify them before submission