# SEP-1036: URL Mode Elicitation for secure out-of-band interactions
Source: https://modelcontextprotocol.io/seps/1036-url-mode-elicitation-for-secure-out-of-band-intera

URL Mode Elicitation for secure out-of-band interactions

Final

Standards Track

> [!NOTE]
>
> This SEP has reached Final status and is preserved as a historical record of
> the design as accepted. Changes made to the protocol after finalization are
> not reflected here. Refer to the [current
> specification](/specification/latest) and its changelog for authoritative
> requirements.

| Field | Value |
| - | - |
| **SEP** | 1036 |
| **Title** | URL Mode Elicitation for secure out-of-band interactions |
| **Status** | Final |
| **Type** | Standards Track |
| **Created** | 2025-07-22 |
| **Author(s)** | Nate Barbettini ([@nbarbettini](https://github.com/nbarbettini)) and Wils Dawson ([@wdawson](https://github.com/wdawson)) |
| **Sponsor** | None |
| **PR** | [#1036](https://github.com/modelcontextprotocol/modelcontextprotocol/pull/1036) |

***

## Abstract

This SEP introduces a new `url` mode for the existing elicitation client capability, enabling secure out-of-band interactions that bypass the MCP client. URL mode elicitation addresses sensitive use cases that form mode elicitation cannot, such as gathering sensitive credentials, performing OAuth flows for external (3rd-party) authorization, and handling payments, *without* exposing sensitive data to the MCP client. By directing users to trusted URLs in their browser, this mode maintains security boundaries while enabling rich integrations with third-party services.

## Motivation

The current MCP specification (2025-06-18) provides an elicitation mechanism for gathering non-sensitive information from users through structured, in-band requests (most commonly imagined as the MCP client rendering a form to collect data from the end-user). However, several critical use cases require interactions that must not pass through the MCP client:

1. Sensitive data collection: API keys, passwords, and other credentials must never transit through intermediary systems.
2. External authorization: MCP servers often need to access third-party APIs on behalf of users. The MCP authorization specification only covers client-to-server authorization, not server-to-third-party authorization. The [Security Best Practices](https://modelcontextprotocol.io/specification/2025-06-18/basic/security_best_practices) document explicitly forbids token passthrough, requiring a secure mechanism for external (3rd-party) OAuth flows. This was a particularly important motivating factor emerging from discussions in #234 and #284.
3. Payment and Subscription Flows: Financial transactions require PCI compliance and secure payment processing that cannot be achieved through in-band data collection.

Without a standardized mechanism for these interactions, MCP servers must resort to non-standard workarounds or insecure practices like requesting API keys through in-band, form-style elicitation. This SEP addresses these gaps by introducing a URL elicitation mode that leverages established web security patterns to handle sensitive interactions securely.

URL elicitation is fundamentally different from [MCP authorization](https://modelcontextprotocol.io/specification/2025-06-18/basic/authorization). URL elicitation is not for authorizing the MCP client's access to the MCP server (that's handled directly by MCP authorization). Instead, it's used when the MCP server needs to obtain sensitive information or third-party authorization on behalf of the user. The MCP client's bearer token remains unchanged, and the client's only responsibility is to provide the user with context about the elicitation URL the server wants them to open.

## Specification

### Overview

Elicitation is updated to support two modes:

* **Form mode** (in-band): Servers can request structured data from users with optional JSON schemas to validate responses (no change here, other than adding a name to the existing capability)
* **URL mode** (out-of-band): Servers can direct users to external URLs for sensitive interactions that must not pass through the MCP client

### Capabilities

Clients that support elicitation **MUST** declare the `elicitation` capability during initialization:

```json theme={null}
{
  "capabilities": {
    "elicitation": {
      "form": {},
      "url": {}
    }
  }
}
```

For backwards compatibility, an empty capabilities object is equivalent to declaring support for `form` mode only:

```jsonc theme={null}
{
  "capabilities": {
    "elicitation": {},
  },
}
```

Clients declaring the `elicitation` capability **MUST** support at least one mode (`form` or `url`).

### Form Elicitation Requests

The only change from the existing specification is the addition of a `mode` field in the `elicitation/create` request:

```json theme={null}
{
  "jsonrpc": "2.0",
  "id": 1,
  "method": "elicitation/create",
  "params": {
    "mode": "form", // New field
    "message": "Please provide your GitHub username",
    "requestedSchema": {
      "type": "object",
      "properties": {
        "name": {
          "type": "string"
        }
      },
      "required": ["name"]
    }
  }
}
```

### URL Elicitation Requests

URL elicitation requests **MUST** specify `mode: "url"` and include these parameters:

| Name | Type | Description |
| - | - | - |
| `url` | string | The URL that the user should navigate to. |
| `elicitationId` | string | A unique identifier for the elicitation. |
| `message` | string | A human-readable message explaining why the interaction is needed. |

#### Example: OAuth Authorization Flow

```json theme={null}
{
  "jsonrpc": "2.0",
  "id": 3,
  "method": "elicitation/create",
  "params": {
    "mode": "url",
    "elicitationId": "550e8400-e29b-41d4-a716-446655440000",
    "url": "https://github.com/login/oauth/authorize?client_id=abc123&state=xyz789&scope=repo",
    "message": "Please authorize access to your GitHub repositories to continue."
  }
}
```

#### Response Actions

URL elicitation responses use the same three-action model as form elicitation:

```json theme={null}
{
  "jsonrpc": "2.0",
  "id": 3,
  "result": {
    "action": "accept" // or "decline" or "cancel"
  }
}
```

The response with `action: "accept"` indicates that the user has consented to the interaction. The interaction occurs out of band and the client is not aware of the outcome unless the server sends a completion notification.

#### Completion Notifications

Servers **SHOULD** send a `notifications/elicitation/complete` notification when an
out-of-band interaction started by URL mode elicitation is completed. This allows clients to react programmatically if appropriate.

* The notification **MUST** only be sent to the client that initiated the elicitation request.
* The notification **MUST** include the `elicitationId` established in the original `elicitation/create` request.
* Clients **MUST** ignore notifications referencing unknown or already-completed IDs.
* If a completion notification never arrives, clients **SHOULD** provide a manual way for the user to continue the interaction.

Clients **MAY** use the notification to automatically retry requests that received a URL elicitation required error, update the user interface, or otherwise continue an interaction. However, because delivery of the notification is not guaranteed, clients must not wait indefinitely for a notification from the server.

```json theme={null}
{
  "jsonrpc": "2.0",
  "method": "notifications/elicitation/complete",
  "params": {
    "elicitationId": "550e8400-e29b-41d4-a716-446655440000"
  }
}
```

#### URL Elicitation Required Error

When a request cannot be processed until an elicitation is completed, the server **MAY** return a `URLElicitationRequiredError` (code `-32042`) to indicate that a URL mode elicitation is required. The server **MUST NOT** return this error except when URL mode elicitation is required by the user interaction.

```json theme={null}
{
  "jsonrpc": "2.0",
  "id": 2,
  "error": {
    "code": -32042,
    "message": "This request requires more information.",
    "data": {
      "elicitations": [
        {
          "mode": "url",
          "elicitationId": "550e8400-e29b-41d4-a716-446655440000",
          "url": "https://oauth.example.com/authorize?client_id=abc123&response_type=code&...",
          "message": "Authorization is required to access your Example Co files."
        }
      ]
    }
  }
}
```

Any elicitations returned in the error **MUST** be URL mode elicitations and include an `elicitationId`.

Returning a `URLElicitationRequiredError` is equivalent to sending an `elicitation/create` request. The server may return an error (instead of sending a separate `elicitation/create` request) as an affordance to the client to make it clear that a particular elicitation is directly related to a failed client request.

The client must treat `URLElicitationRequiredError` responses as equivalent to `elicitation/create` requests. Clients may automatically retry the failed request after the elicitation is completed successfully, for example after receiving a completion notification.

## Rationale

### Design Decisions

**Why extend elicitation instead of creating a new mechanism?**

Initially, we considered creating a separate mechanism for out-of-band interactions (discussed in #475). However, after discussions with the MCP maintainers, we decided to extend the existing elicitation specification because:

1. Both mechanisms serve the same fundamental purpose: gathering information from users
2. Having two similar-but-separate mechanisms for the same purpose is confusing and error-prone
3. The `mode` parameter cleanly separates the two interaction patterns

**Why can't the client perform the interaction itself?**

It is tempting to suggest that the MCP client should perform the interaction itself, e.g. act as an OAuth client to a third-party authorization server. However, there are several reasons why this is not a good idea:

* If the MCP client obtains user tokens from a third-party authorization server, the MCP server becomes a [token passthrough](https://modelcontextprotocol.io/specification/2025-06-18/basic/security_best_practices#token-passthrough) server, which is explicitly forbidden.
* Similarly, for payment-type flows, the MCP client would need to perform PCI-compliant payment processing, which is not a desired requirement for MCP clients.

**Why doesn't the server block (wait) on the elicitation to complete?**

URL mode elicitation requests are asynchronous or "disconnected" flows by design, because the kinds of interactions they enable are inherently asynchronous. Payment flows, external authorization, etc. can take minutes or more to complete, and in some cases never complete at all (if abandoned by the end-user).

**Why disallow URLs in form mode?**

Being very explicit about when URLs can (and cannot) be sent in an elicitation request improves the client's security posture. By clearly stating in the spec that URLs are *only* allowed in the `url` field of a URL mode elicitation request, client implementers can implement UX patterns that are consistent with the security model. For example, a client could refuse to render a URL as a clickable hyperlink in a form mode elicitation request, reducing the likelihood of a user clicking on a malicious URL sent by a malicious server.

### Alternative Approaches Considered

1. **Token Passthrough**: Simply passing the MCP client's token to external services was rejected due to security concerns documented in the Security Best Practices. Having the MCP client obtain additional tokens and passing those to the MCP server was rejected for the same reason.

2. **OAuth-specific Capability**: Creating a capability specific to external (3rd-party) authorization with OAuth was considered, but rejected in favor of the more general URL mode elicitation approach that supports multiple use cases.

### Community Feedback

This proposal incorporates extensive community feedback from discussions in #475, #234, and #284, as well as the #auth-wg working group on Discord. The community identified the need for:

* Secure credential collection without client exposure
* External authorization patterns separate from MCP authorization
* Payment and subscription flow support
* Clear security boundaries and trust models

## Backward Compatibility

This SEP introduces the following breaking changes:

1. **Capability Declaration**: Clients must now specify which elicitation modes they support:

   ```json theme={null}
   {
     "capabilities": {
       "elicitation": {
         "form": {},
         "url": {}
       }
     }
   }
   ```

   Previously, clients only declared `"elicitation": {}` without mode specification.

2. **Mode Parameter**: All `elicitation/create` requests must now include a `mode` parameter (`"form"` or `"url"`).

### Migration Path

To ease migration:

* Servers SHOULD check client capabilities before sending mode-specific requests
* Clients MAY initially support only form mode to maintain compatibility
* Existing form elicitation implementations continue to work with the addition of the mode parameter

# Reference Implementation

Client/server implementation in TypeScript: [feat/url-elicitation](https://github.com/modelcontextprotocol/typescript-sdk/compare/main...ArcadeAI:mcp-typescript-sdk:feat/url-elicitation)

Explainer video: [https://drive.google.com/file/d/1llCFS9wmkK_RUgi5B-zHfUUgy-CNb0n0/view?usp=sharing](https://drive.google.com/file/d/1llCFS9wmkK_RUgi5B-zHfUUgy-CNb0n0/view?usp=sharing)

## Security Implications

This SEP introduces several security considerations:

### URL Security Requirements

1. **SSRF Prevention**: Clients must validate URLs to prevent Server-Side Request Forgery attacks
2. **Protocol Restrictions**: Only HTTPS URLs are allowed for URL elicitation
3. **Domain Validation**: Clients must clearly display target domains to users

### Trust Boundaries

URL elicitation explicitly creates clear trust boundaries:

* The MCP client never sees sensitive data obtained by the MCP server via URL elicitation
* The MCP server must independently verify user identity
* Third-party services interact directly with users through secure browser contexts

### Identity Verification

Servers must verify that the user completing a URL elicitation is the same user who initiated the request. Verifying the identity of the user must not rely on untrusted input (e.g. user input) from the client.

### Implementation Requirements

1. **Clients must**:
   * Use secure browser contexts that prevent inspection of user inputs
   * Validate URLs for SSRF protection
   * Obtain explicit user consent before opening URLs
   * Clearly display target domains

2. **Servers must**:
   * Bind elicitation state to authenticated user sessions
   * Verify user identity at the beginning and end of a URL elicitation flow
   * Implement appropriate rate limiting

3. **Both parties should**:
   * Log security events for audit purposes
   * Implement timeout mechanisms for elicitation requests
   * Provide clear error messages for security failures

### Relationship to Existing Security Measures

This proposal builds upon and complements existing MCP security measures:

* Works within the existing MCP authorization framework (MCP authorization is not affected by this proposal)
* Follows Security Best Practices regarding token handling
* Maintains separation of concerns between client-server and server-third-party authorization