# SEP-1046: Support OAuth client credentials flow in authorization
Source: https://modelcontextprotocol.io/seps/1046-support-oauth-client-credentials-flow-in-authoriza

Support OAuth client credentials flow in authorization

Final

Standards Track

> [!NOTE]
>
> This SEP has reached Final status and is preserved as a historical record of
> the design as accepted. Changes made to the protocol after finalization are
> not reflected here. Refer to the [current
> specification](/specification/latest) and its changelog for authoritative
> requirements.

| Field | Value |
| - | - |
| **SEP** | 1046 |
| **Title** | Support OAuth client credentials flow in authorization |
| **Status** | Final |
| **Type** | Standards Track |
| **Created** | 2025-07-23 |
| **Author(s)** | Darin McAdams ([@D-McAdams](https://github.com/D-McAdams) ) |
| **Sponsor** | None |
| **PR** | [#1046](https://github.com/modelcontextprotocol/modelcontextprotocol/pull/1046) |

***

## Abstract

Recommends adding the OAuth client credentials flow to the authorization spec to enable machine-to-machine scenarios.

### Motivation

The original authorization spec mentioned the client credentials flow, but it was dropped in subsequent revisions. Therefore, the spec is currently silent on how to solve machine-to-machine scenarios where an end-user is unavailable for interactive authorization.

### Specification

The authorization spec would be amended to list the OAuth client credentials flow as being allowed. Adhering to the patterns established by OAuth 2.1, the specification would RECOMMEND the use of asymmetric methods defined in RFC 753 (JWT Assertions), but also allow client secrets.

As guidance to implementors, the spec overview would also be updated to describe the different flows and when each is applicable. In addition, to address a common question, the spec would be updated to indicate that implementors may implement other authorization scenarios beyond what's defined; emphasizing that the specification defines the baseline requirements.

### Rationale

To maximize interoperability (and minimize SDK complexity), this change would intentionally constrain the client credentials flow to two options:

1. JWT Assertions as per RFC 7523 (RECOMMENDED)
2. Client Secrets via HTTP Basic authentication (Allowed for maximum compatibility with existing systems)

Other options, such as mTLS, are not included.

While the spec encourages the use of RFC 7523 (JWT Assertions), it does not yet specify how to populate the JWT contents nor how to discover the client's JWKS URI to validate the JWT. In future iterations of the spec, it will be beneficial to do so. However, this was currently left unspecified pending maturity of other RFCs that can define these profiles. The other RFCs include [WIMSE Headless JWT Authentication](https://www.ietf.org/archive/id/draft-levy-wimse-headless-jwt-authentication-01.html) (for specifying JWT contents) and [Client ID Metadata](https://datatracker.ietf.org/doc/draft-parecki-oauth-client-id-metadata-document/) (for specifying the JWKS URI). This revision intentionally leaves extensibility for these future profiles. As a practical matter, this means implementers needing to ship solutions ASAP will most likely use client secrets which are widely supported today, whereas the JWT Assertion pattern represents the longer-term direction.

### Backward Compatibility

This change is fully backward compatible. It introduces a new authorization flow, but does not alter the existing flows.

### Security Implications

The specification refers to the existing OAuth security guidance.