# SEP-414: Document OpenTelemetry Trace Context Propagation Conventions
Source: https://modelcontextprotocol.io/seps/414-request-meta

Document OpenTelemetry Trace Context Propagation Conventions

Final

Standards Track

> [!NOTE]
>
> This SEP has reached Final status and is preserved as a historical record of
> the design as accepted. Changes made to the protocol after finalization are
> not reflected here. Refer to the [current
> specification](/specification/latest) and its changelog for authoritative
> requirements.

| Field | Value |
| - | - |
| **SEP** | 414 |
| **Title** | Document OpenTelemetry Trace Context Propagation Conventions |
| **Status** | Final |
| **Type** | Standards Track |
| **Created** | 2025-04-25 |
| **Author(s)** | Adrian Cole ([@codefromthecrypt](https://github.com/codefromthecrypt)) |
| **Sponsor** | Marcelo Trylesinski ([@Kludex](https://github.com/Kludex)) |
| **PR** | [#414](https://github.com/modelcontextprotocol/modelcontextprotocol/pull/414) |

***

## Abstract

This SEP documents conventions for OpenTelemetry (OTel) trace context propagation in MCP.

[OTel semantic conventions for MCP](https://github.com/open-telemetry/semantic-conventions/blob/e126ea9105b15912ccd80deab98929025189b696/docs/gen-ai/mcp.md#context-propagation)
specify using `_meta` as the carrier for W3C Trace Context keys. This is already in practice in the
C# SDK and other implementations.

This specification documents an exception to the DNS prefixing convention for keys in `_meta`.
This enables interoperability across existing and new implementations and serves as a foundation
for related SEPs (such as [SEP-2028](https://github.com/modelcontextprotocol/modelcontextprotocol/pull/2028)).

## Specification

This SEP adds documentation to the MCP specification, noting:

1. When OTel trace context is propagated via `_meta`, the keys `traceparent`, `tracestate`, and
   `baggage` follow [W3C Trace Context](https://www.w3.org/TR/trace-context/) and
   [W3C Baggage](https://www.w3.org/TR/baggage/) value formats.

2. A non-normative example showing trace context in `_meta`.

3. A note clarifying why this an exception to DNS prefixing keys in `_meta`: to remain
   compatible with existing implementations and the OpenTelemetry semantic conventions.

See [agentclientprotocol/agent-client-protocol#297](https://github.com/agentclientprotocol/agent-client-protocol/pull/297)
for equivalent documentation changes in ACP.

### Non-normative example

```json theme={null}
{
  "jsonrpc": "2.0",
  "id": 2,
  "method": "tools/call",
  "params": {
    "name": "get_weather",
    "arguments": {
      "location": "New York"
    },
    "_meta": {
      "traceparent": "00-0af7651916cd43dd8448eb211c80319c-00f067aa0ba902b7-01"
    }
  }
}
```

## Rationale

### Why document this?

This is currently documented elsewhere, but not as an MCP specification. Doing so ensures that
SEPs depending on this pattern can complete, as well as other SDKs in and outside the MCP org
can as well, such as [Logfire](https://github.com/pydantic/logfire/blob/09232402fd7e268c667db59d1e9f890ed30f7850/logfire/_internal/integrations/mcp.py#L149-L162) and [ToolHive](https://github.com/stacklok/toolhive/issues/3399).

If we don't document this shared concern, differing interpretations could materialize, such
as namespacing traceparent like `io.modelcontextprotocol.traceparent`, which will break traces
and log correlation.

### Related SEPs

* [SEP-1788](https://github.com/modelcontextprotocol/modelcontextprotocol/issues/1788) - reserved
  keys in `_meta`; should be updated with `traceparent`, `tracestate`, and `baggage` when this
  SEP is implemented
* [SEP-2028](https://github.com/modelcontextprotocol/modelcontextprotocol/pull/2028) - builds on
  this SEP for forwarding `_meta` values to HTTP headers

## Backward Compatibility

This SEP documents existing conventions and is backward compatible.

## Security Implications

Trace context in `_meta` may include correlation IDs. Implementations should follow existing
data-handling guidance appropriate to their environment.

## Reference Implementation

Existing implementations using this pattern:

* [C# SDK instrumentation](https://github.com/modelcontextprotocol/csharp-sdk/blob/main/src/ModelContextProtocol.Core/Diagnostics.cs)
* [Python SDK instrumentation](https://github.com/modelcontextprotocol/python-sdk/pull/1693)
* [OpenInference MCP instrumentation (Python)](https://github.com/Arize-ai/openinference/tree/main/python/instrumentation/openinference-instrumentation-mcp)
* [OpenInference MCP instrumentation (TypeScript)](https://github.com/Arize-ai/openinference/tree/main/js/packages/openinference-instrumentation-mcp)
* [Envoy AI Gateway](https://github.com/envoyproxy/ai-gateway/blob/6331b54aef81dd6c8d3d184acc4e2cb8167cea2a/internal/tracing/tracingapi/mcp.go)
* [Logfire](https://github.com/pydantic/logfire/blob/09232402fd7e268c667db59d1e9f890ed30f7850/logfire/_internal/integrations/mcp.py#L149-L162)
* [ToolHive](https://github.com/stacklok/toolhive/issues/3399)