# SEP-932: Model Context Protocol Governance
Source: https://modelcontextprotocol.io/seps/932-model-context-protocol-governance

Model Context Protocol Governance

Final

Process

> [!NOTE]
>
> This SEP has reached Final status and is preserved as a historical record of
> the design as accepted. Changes made to the protocol after finalization are
> not reflected here. Refer to the [current
> specification](/specification/latest) and its changelog for authoritative
> requirements.

| Field | Value |
| - | - |
| **SEP** | 932 |
| **Title** | Model Context Protocol Governance |
| **Status** | Final |
| **Type** | Process |
| **Created** | 2025-07-08 |
| **Author(s)** | David Soria Parra |
| **Sponsor** | None |
| **PR** | [#931](https://github.com/modelcontextprotocol/modelcontextprotocol/pull/931) |

***

## Abstract

This SEP establishes the formal governance model for the Model Context Protocol (MCP) project. It defines the organizational structure, decision-making processes, and contribution guidelines necessary for transparent and effective project stewardship. The proposal introduces a hierarchical governance structure with clear roles and responsibilities, along with the Specification Enhancement Proposal (SEP) process for managing protocol changes.

## Motivation

As the Model Context Protocol grows in adoption and complexity, the need for formal governance becomes critical. The current informal decision-making process lacks:

1. **Transparency**: Community members have no clear visibility into how decisions are made
2. **Participation Pathways**: Contributors lack defined ways to influence project direction
3. **Accountability**: No formal structure exists for resolving disputes or contentious issues
4. **Scalability**: Ad-hoc processes cannot scale with growing community and technical complexity

Without formal governance, the project risks:

* Fragmentation of the ecosystem
* Unclear or inconsistent technical decisions
* Reduced community trust and participation
* Inability to effectively manage contributions at scale

## Rationale

The proposed governance model draws inspiration from successful open source projects like Python, PyTorch, and Rust. Key design decisions include:

### Hierarchical Structure

We chose a hierarchical model (Contributors → Maintainers → Core Maintainers → Lead Maintainers) that is effectively how the project decisions are made today. From there we will continue to evolve governance in the best interest of the project.

### Individual vs Corporate Membership

Membership is explicitly tied to individuals rather than companies to:

* Ensure decisions prioritize protocol integrity over corporate interests
* Prevent capture by any single organization
* Maintain continuity when individuals change employers

### SEP Process

The Specification Enhancement Proposal process ensures:

* All protocol changes undergo thorough review
* Community input is systematically collected
* Design decisions are documented for posterity
* Implementation precedes finalization

## Specification

### Governance Structure

#### Contributors

* Any individual who files issues, submits pull requests, or participates in discussions
* No formal membership or approval required

#### Maintainers

* Responsible for specific components (SDKs, documentation, etc.)
* Appointed by Core Maintainers
* Have write/admin access to their repositories
* May establish component-specific processes

#### Core Maintainers

* Deep understanding of MCP specification required
* Responsible for protocol evolution and project direction
* Meet bi-weekly for decisions
* Can veto maintainer decisions by majority vote
* Current members listed in governance documentation

#### Lead Maintainers

* Justin Spahr-Summers and David Soria Parra
* Can veto any decision
* Appoint/remove Core Maintainers
* Admin access to all infrastructure

## Backwards Compatibility

N/A

## Reference Implementation

See #931

1. **Documentation Files**:
   * `/docs/community/governance.mdx` - Full governance documentation
   * `/docs/community/sep-guidelines.mdx` - SEP process guidelines

## Security Implications

N/A