# SEP-973: Expose additional metadata for Implementations, Resources, Tools and Prompts
Source: https://modelcontextprotocol.io/seps/973-expose-additional-metadata-for-implementations-res

Expose additional metadata for Implementations, Resources, Tools and Prompts

Final

Standards Track

> [!NOTE]
>
> This SEP has reached Final status and is preserved as a historical record of
> the design as accepted. Changes made to the protocol after finalization are
> not reflected here. Refer to the [current
> specification](/specification/latest) and its changelog for authoritative
> requirements.

| Field | Value |
| - | - |
| **SEP** | 973 |
| **Title** | Expose additional metadata for Implementations, Resources, Tools and Prompts |
| **Status** | Final |
| **Type** | Standards Track |
| **Created** | 2025-07-15 |
| **Author(s)** | [@jesselumarie](https://github.com/jesselumarie) |
| **Sponsor** | None |
| **PR** | [#973](https://github.com/modelcontextprotocol/modelcontextprotocol/pull/973) |

***

## Abstract

This SEP proposes adding two optional fields—`icons` and `websiteUrl`. The `icons` and `websiteUrl` would be added to the `Implementation` schema so that clients can visually identify third-party implementations and link directly to their documentation. The `icons` parameter will also be added to the `Tool`, `Resource` and `Prompt` schemas. While this can be used by both servers and clients for all implementations, we expect it to be used initially for server-provided implementations.

## Motivation

### Current State

Current implementations only expose namespaced metadata, forcing clients to display generic labels with no visual cues.

![Image](https://github.com/user-attachments/assets/0708a467-ed16-4654-8017-47fc30df9b23)

### Proposed State

The proposed implementation would allow us to add visual affordances and links to documentation, making it easier to visually identify which servers/clients are providing an implementation e.g. a tool in a slash command interface:

![Image](https://github.com/user-attachments/assets/2989b847-8a35-4c49-bb73-d27828df4df6)

* **Visual Affordance:** Icons make it immediately clear to users which tool or resource source is in use.
* **Discoverability:** A link to documentation (`websiteUrl`) allows clients to direct users to more information with a single click.

## Rationale

This design builds on prior work in web manifests (MDN) and consolidates community feedback:

* **Consolidation of PRs:** Merges the changes from PR #417 and PR #862 into a single, cohesive enhancement.
* **Flexible Icon Sizes:** Supports multiple icon sizes (e.g., `48x48`, `96x96`, or `any` for vector formats) to accommodate different client UI needs.
* **Optional Fields:** By making both fields optional, existing implementations remain fully compatible.

## Specification

Extend the `Implementation` object as follows:

```typescript theme={null}
/**
 * A url pointing to an icon URL or a base64-encoded data URI
 *
 * Clients that support rendering icons MUST support at least the following MIME types:
 * - image/png - PNG images (safe, universal compatibility)
 * - image/jpeg (and image/jpg) - JPEG images (safe, universal compatibility)
 *
 * Clients that support rendering icons SHOULD also support:
 * - image/svg+xml - SVG images (scalable but requires security precautions)
 * - image/webp - WebP images (modern, efficient format)
 */
export interface Icon {
  /**
   * A standard URI pointing to an icon resource.
   *
   * Consumers MUST takes steps to ensure URLs serving icons are from the
   * same domain as the client/server or a trusted domain.
   *
   * Consumers MUST take appropriate precautions when consuming SVGs as they can contain
   * executable JavaScript
   *
   * @format uri
   */
  src: string;
  /** Optional override if the server’s MIME type is missing or generic. */
  mimeType?: string;
  /** e.g. "48x48", "any" (for SVG), or "48x48 96x96" */
  sizes?: string;
}

/**
 * Describes the MCP implementation
 */
export interface Implementation extends BaseMetadata {
  version: string;
  /**
   * An optional list of icons for this implementation.
   * This can be used by clients to display the implementation in a user interface.
   * Each icon should have a `kind` property that specifies whether it is a data representation or a URL source, a `src` property that points to the icon file or data representation, and may also include a `mimeType` and `sizes` property.
   * The `mimeType` property should be a valid MIME type for the icon file, such as "image/png" or "image/svg+xml".
   * The `sizes` property should be a string that specifies one or more sizes at which the icon file can be used, such as "48x48" or "any" for scalable formats like SVG.
   * The `sizes` property is optional, and if not provided, the client should assume that the icon can be used at any size.
   */
  icons?: Icon[];
  /**
   * An optional URL of the website for this implementation.
   *
   * Consumers MUST takes steps to ensure URLs serving icons are from the
   * same domain as the client/server or a trusted domain.
   *
   * Consumers MUST take appropriate precautions when consuming SVGs as they can contain
   * executable JavaScript
   *
   * @format: uri
   */
  websiteUrl?: string;
}
```

Extend the `Tool`, `Resource` and `Prompt` interfaces with the following type:

```typescript theme={null}
  /**
   * An optional list of icons for a resource.
   * This can be used by clients to display the resource's icon in a user interface.
   * Each icon should have a `kind` property that specifies whether it is a data representation or a URL source, a `src` property that points to the icon file or data representation, and may also include a `mimeType` and `sizes` property.
   * The `mimeType` property should be a valid MIME type for the icon file, such as "image/png" or "image/svg+xml".
   * The `sizes` property should be a string that specifies one or more sizes at which the icon file can be used, such as "48x48" or "any" for scalable formats like SVG.
   * The `sizes` property is optional, and if not provided, the client should assume that the icon can be used at any size.
   */
  icons?: Icon[];
```

## Backwards Compatibility

Both icons and websiteUrl are optional fields; clients that ignore them will fall back to existing behavior.

## Security Implications

This shouldn't introduce any new security implications.