# SEP-985: Align OAuth 2.0 Protected Resource Metadata with RFC 9728
Source: https://modelcontextprotocol.io/seps/985-align-oauth-20-protected-resource-metadata-with-rf

Align OAuth 2.0 Protected Resource Metadata with RFC 9728

Final

Standards Track

> [!NOTE]
>
> This SEP has reached Final status and is preserved as a historical record of
> the design as accepted. Changes made to the protocol after finalization are
> not reflected here. Refer to the [current
> specification](/specification/latest) and its changelog for authoritative
> requirements.

| Field | Value |
| - | - |
| **SEP** | 985 |
| **Title** | Align OAuth 2.0 Protected Resource Metadata with RFC 9728 |
| **Status** | Final |
| **Type** | Standards Track |
| **Created** | 2025-07-16 |
| **Author(s)** | sunishsheth2009 |
| **Sponsor** | None |
| **PR** | [#985](https://github.com/modelcontextprotocol/modelcontextprotocol/pull/985) |

***

## Abstract

This proposal brings the MCP spec's handling of OAuth 2.0 Protected Resource Metadata in line with [RFC 9728](https://datatracker.ietf.org/doc/html/rfc9728#name-obtaining-protected-resourc).

Currently, the MCP spec requires the use of the HTTP WWW-Authenticate header when returning a 401 Unauthorized to indicate the location of the protected resource metadata. However, [RFC 9728, Section 5](https://datatracker.ietf.org/doc/html/rfc9728#section-5) states:

“A protected resource MAY use the WWW-Authenticate HTTP response header field, as discussed in RFC 9110, to return a URL to its protected resource metadata to the client.”

This suggests that the MCP spec could be made more flexible while still maintaining RFC compliance.

## Rationale

Many large-scale, dynamic, multi-tenant environments rely on a centralized authentication service separate from the backend resource servers. In such deployments, injecting WWW-Authenticate headers from backend services is non-trivial due to separation of concerns and infrastructure complexity.

In these scenarios, having the option to discover metadata via a well-known URL provides a practical path forward for easier MCP adoption. Requiring only the header would impose significant communication overhead between components, especially when hundreds or thousands of MCP instances are created and destroyed dynamically. Also if there are specific managed MCP servers, adopting headers across centralized system would add significant overhead.

While this increases complexity for clients—who must now implement logic to probe metadata endpoints—it reduces friction for server deployments and may encourage broader adoption. There are tradeoffs:

Pros for Server Developers: Avoid complex header injection; simplifies integration in distributed environments.

Cons for Client Developers: Clients must fall back to metadata discovery logic when the header is absent, increasing client complexity.

## Proposed State

Update the MCP spec to:

```
Clients MUST interpret the WWW-Authenticate header, and fallback to probing for metadata if not present.
Servers SHOULD return the WWW-Authenticate header
```

**The reason for deviating a bit on the RFC:**
Go with SHOULD over MAY for WWW-Authenticate is that it makes supporting other features, such as incremental authorization easier (e.g. you make a request for a tool, but need additional scopes, and receive a WWW-Authenticate challenge indicating the scopes).

Based on the above, following the updated flow:

* Attempt the MCP request without a token.
* If a 401 Unauthorized response is received: Check for a WWW-Authenticate header. If present and includes the resource_metadata parameter, use it to locate the resource metadata.
* If the header is absent or does not include resource_metadata, fallback to requesting /.well-known/oauth-protected-resource.

This change allows more flexible deployment models without removing existing capabilities.

```mermaid theme={null}
sequenceDiagram
    participant C as Client
    participant M as MCP Server (Resource Server)
    participant A as Authorization Server

    Note over C: Attempt unauthenticated MCP request
    C->>M: MCP request without token
    M-->>C: HTTP 401 Unauthorized (may include WWW-Authenticate header)

    alt Header includes resource_metadata
        Note over C: Extract resource_metadata URL from header
        C->>M: GET resource_metadata URI
        M-->>C: Resource metadata with authorization server URL
    else No resource_metadata in header
        Note over C: Fallback to metadata probing
        C->>M: GET /.well-known/oauth-protected-resource
        alt Metadata found
            M-->>C: Resource metadata with authorization server URL
        else Metadata not found
            Note over C: Abort or use pre-configured values
        end
    end

    Note over C: Validate RS metadata,<br />build AS metadata URL

    C->>A: GET /.well-known/oauth-authorization-server
    A-->>C: Authorization server metadata

    Note over C,A: OAuth 2.1 authorization flow happens here

    C->>A: Token request
    A-->>C: Access token

    C->>M: MCP request with access token
    M-->>C: MCP response
    Note over C,M: MCP communication continues with valid token
```

## Backward Compatibility

This proposal is fully backward-compatible.

It retains support for the WWW-Authenticate header (already in the spec) and introduces a fallback mechanism using the .well-known metadata path, which is already defined in MCP as a MUST-support location.

Clients that already support metadata probing benefit from improved interoperability. Servers are not required to emit the WWW-Authenticate header if it is infeasible, but doing so is still encouraged to reduce client complexity and enable future extensibility.