# SEP-986: Specify Format for Tool Names
Source: https://modelcontextprotocol.io/seps/986-specify-format-for-tool-names

Specify Format for Tool Names

Final

Standards Track

> [!NOTE]
>
> This SEP has reached Final status and is preserved as a historical record of
> the design as accepted. Changes made to the protocol after finalization are
> not reflected here. Refer to the [current
> specification](/specification/latest) and its changelog for authoritative
> requirements.

| Field | Value |
| - | - |
| **SEP** | 986 |
| **Title** | Specify Format for Tool Names |
| **Status** | Final |
| **Type** | Standards Track |
| **Created** | 2025-07-16 |
| **Author(s)** | kentcdodds |
| **Sponsor** | None |
| **PR** | [#986](https://github.com/modelcontextprotocol/modelcontextprotocol/pull/986) |

***

## Abstract

The Model Context Protocol (MCP) currently lacks a standardized format for tool names, resulting in inconsistencies and confusion for both implementers and users. This SEP proposes a clear, flexible standard for tool names: tool names should be 1–64 characters, case-sensitive, and may include alphanumeric characters, underscores (\_), dashes (-), dots (.), and forward slashes (/). This aims to maximize compatibility, clarity, and interoperability across MCP implementations while accommodating a wide range of naming conventions.

## Motivation

Without a prescribed format for tool names, MCP implementations have adopted a variety of naming conventions, including different separators, casing, and character sets. This inconsistency can lead to confusion, errors in tool invocation, and difficulties in documentation and automation. Standardizing the allowed characters and length will:

* Make tool names predictable and interoperable across clients.
* Allow for hierarchical and namespaced tool names (e.g., using / and .).
* Support both human-readable and machine-generated names.
* Avoid unnecessary restrictions that could block valid use cases.

## Rationale

Community discussion highlighted the need for flexibility in tool naming. While some conventions (like lower-kebab-case) are common, many tools and clients use uppercase, underscores, dots, and slashes for namespacing or clarity. The proposed pattern—allowing a-z, A-Z, 0-9, \_, -, ., and /—is based on patterns used in major clients (e.g., VS Code, Claude) and aligns with common conventions in programming and APIs. Restricting spaces and commas avoids parsing issues and ambiguity. The length limit (1–64) is generous enough for most use cases but prevents abuse.

## Specification

* Tool names SHOULD be between 1 and 64 characters in length (inclusive).
* Tool names are case-sensitive.
* Allowed characters: uppercase and lowercase ASCII letters (A-Z, a-z), digits
  (0-9), underscore (\_), dash (-), dot (.), and forward slash (/).
* Tool names SHOULD NOT contain spaces, commas, or other special characters.
* Tool names SHOULD be unique within their namespace.
* Example valid tool names:
  * getUser
  * user-profile/update
  * DATA_EXPORT_v2
  * admin.tools.list

## Backwards Compatibility

This change is not backwards compatible for existing tools that use disallowed characters or exceed the new length limits. To minimize disruption:

* Existing non-conforming tool names SHOULD be supported as aliases for at least one major version, with a deprecation warning.
* Tool authors SHOULD update their documentation and code to use the new format.
* A migration guide SHOULD be provided to assist implementers in updating their tool names.

## Reference Implementation

A reference implementation can be provided by updating the MCP core library to enforce the new tool name validation rules at registration time. Existing tools can be updated to provide aliases for their new conforming names, with warnings for deprecated formats. Example code and migration scripts can be included in the MCP repository.

## Security Implications

None. Standardizing tool name format does not introduce new security risks.