# SEP-990: Enable enterprise IdP policy controls during MCP OAuth flows
Source: https://modelcontextprotocol.io/seps/990-enable-enterprise-idp-policy-controls-during-mcp-o

Enable enterprise IdP policy controls during MCP OAuth flows

Final

Standards Track

> [!NOTE]
>
> This SEP has reached Final status and is preserved as a historical record of
> the design as accepted. Changes made to the protocol after finalization are
> not reflected here. Refer to the [current
> specification](/specification/latest) and its changelog for authoritative
> requirements.

| Field | Value |
| - | - |
| **SEP** | 990 |
| **Title** | Enable enterprise IdP policy controls during MCP OAuth flows |
| **Status** | Final |
| **Type** | Standards Track |
| **Created** | 2025-06-04 |
| **Author(s)** | Aaron Parecki ([@aaronpk](https://github.com/aaronpk)) |
| **Sponsor** | None |
| **PR** | [#646](https://github.com/modelcontextprotocol/modelcontextprotocol/pull/646) |

***

## Abstract

This extension is designed to facilitate secure and interoperable authorization of MCP clients within corporate environments, leveraging existing enterprise identity infrastructure.

* For end users, this removes the need to manually connect and authorize the MCP Client to individual services within the organization.
* For enterprise admins, this enables visibility and control over which MCP Servers are able to be used within the organization.

## How Has This Been Tested?

We have an end to end implementation of this [here](https://github.com/oktadev/okta-cross-app-access-mcp), and in-progress MCP implementations with some partners.

## Breaking Changes

This is designed to augment the existing OAuth profile by providing an alternative when used under an enterprise IdP. MCP clients can opt in to this profile when necessary.

## Additional Context

For more background on this problem, you can refer to my blog post about this here:

[Enterprise-Ready MCP](https://aaronparecki.com/2025/05/12/27/enterprise-ready-mcp)

I also presented this at the MCP Dev Summit in May.

A high level overview of the flow is below:

```mermaid theme={null}
sequenceDiagram
    participant UA as Browser
    participant C as MCP Client
    participant MAS as MCP Authorization Server
    participant MRS as MCP Resource Server
    participant IdP as Identity Provider

    rect rgb(255,255,225)
    C-->>UA: Redirect to IdP
    UA->>+IdP: Redirect to IdP
    Note over IdP: User Logs In
    IdP-->>-UA: IdP Authorization Code
    UA->>C: IdP Authorization Code
    C->>+IdP: Token Request with IdP Authorization Code
    IdP-->-C: ID Token
    end

    note over C: User is logged<br>in to MCP Client.<br>Client stores ID Token.

    C->+IdP: Exchange ID Token for ID-JAG
    note over IdP: Evaluate Policy
    IdP-->-C: Responds with ID-JAG
    C->+MAS: Token Request with ID-JAG
    note over MAS: Validate ID-JAG
    MAS-->-C: MCP Access Token

    loop
    C->>+MRS: Call MCP API with Access Token
    MRS-->>-C: MCP Response with Data
    end
```

> [!IMPORTANT]
>
> **State:** Ready to Review