# SEP-991: Enable URL-based Client Registration using OAuth Client ID Metadata Documents
Source: https://modelcontextprotocol.io/seps/991-enable-url-based-client-registration-using-oauth-c

Enable URL-based Client Registration using OAuth Client ID Metadata Documents

Final

Standards Track

> [!NOTE]
>
> This SEP has reached Final status and is preserved as a historical record of
> the design as accepted. Changes made to the protocol after finalization are
> not reflected here. Refer to the [current
> specification](/specification/latest) and its changelog for authoritative
> requirements.

| Field | Value |
| - | - |
| **SEP** | 991 |
| **Title** | Enable URL-based Client Registration using OAuth Client ID Metadata Documents |
| **Status** | Final |
| **Type** | Standards Track |
| **Created** | 2025-07-07 |
| **Author(s)** | Paul Carleton ([@pcarleton](https://github.com/pcarleton)) Aaron Parecki ([@aaronpk](https://github.com/aaronpk)) |
| **Sponsor** | None |
| **PR** | [#991](https://github.com/modelcontextprotocol/modelcontextprotocol/pull/991) |

***

## Abstract

This SEP proposes adopting OAuth Client ID Metadata Documents as specified in [draft-parecki-oauth-client-id-metadata-document-03](https://datatracker.ietf.org/doc/draft-parecki-oauth-client-id-metadata-document/) as an additional client registration mechanism for the Model Context Protocol (MCP). This approach allows OAuth clients to use HTTPS URLs as client identifiers, where the URL points to a JSON document containing client metadata. This specifically addresses the common MCP scenario where servers and clients have no pre-existing relationship, enabling servers to trust clients without pre-coordination while maintaining full control over access policies.

## Motivation

The Model Context Protocol currently supports two client registration approaches:

1. **Pre-registration**: Requires either client developers or users to manually register clients with each server
2. **Dynamic Client Registration (DCR)**: Allows just-in-time registration by sending client metadata to a register endpoint on the Authorization server.

Both approaches have significant limitations for MCP's use case where clients frequently need to connect to servers they've never encountered before:

* Pre-registration by developers is impractical as servers may not exist when clients ship
* Pre-registration by users creates poor UX requiring manual credential management
* DCR requires servers to manage unbounded databases, handle expiration, and trust self-asserted metadata

### The Target Use Case: No Pre-existing Relationship

This proposal specifically targets the common MCP scenario where:

* A user wants to connect a client to a server they've discovered
* The client developer has never heard of this server
* The server operator has never heard of this client
* Both parties need to establish trust without prior coordination

For scenarios with pre-existing relationships, pre-registration remains the optimal solution. However, MCP's value comes from its ability to connect arbitrary clients and servers, making the "no pre-existing relationship" case critical to address.

Relatedly, there are many more MCP servers than there are clients (similar to how there are many more web browsers than API's). A common scenario is an MCP server developer wanting to restrict usage to a set of clients they trust.

### Key Innovation: Server-Controlled Trust Without Pre-Coordination

Client ID Metadata Documents enable a unique trust model where:

1. **Servers can trust clients they've never seen before** based on:
   * The HTTPS domain hosting the metadata
   * The metadata content itself
   * Domain reputation and security policies

2. **Servers maintain full control** through flexible policies:
   * **Open Servers**: Can accept any HTTPS client_id, enabling maximum interoperability
   * **Protected Servers**: Can restrict to trusted domains or specific clients

3. **No client pre-coordination required**:
   * Clients don't need to know about servers in advance
   * Clients just need to host their metadata document
   * Trust flows from the client's domain, not prior registration

## Specification Changes

The change to the specification will be adding Client ID Metadata documents as a SHOULD, and changing DCR to a MAY, as we think that Client ID Metadata documents are a better default option for this scenario.

We will primarily rely on the text in the linked RFC, aiming not to repeat most of it. Below is a short version of what we'll need to specify.

```mermaid theme={null}
  sequenceDiagram
      participant User
      participant Client as MCP Client
      participant Server as Authorization Server
      participant Metadata as Metadata Endpoint<br/>(Client's HTTPS URL)
      participant Resource as MCP Server

      Note over Client,Metadata: Client hosts metadata at<br/>https://app.example.com/oauth/metadata.json

      User->>Client: Initiates connection to MCP Server
      Client->>Server: Authorization Request<br/>client_id=https://app.example.com/oauth/metadata.json<br/>redirect_uri=http://localhost:3000/callback

      Note over Server: Authenticates user


      Note over Server: Detects URL-formatted client_id

      Server->>Metadata: GET https://app.example.com/oauth/metadata.json
      Metadata-->>Server: JSON Metadata Document<br/>{client_id, client_name, redirect_uris, ...}

      Note over Server: Validates:<br/>1. client_id matches URL<br/>2. redirect_uri in allowed list<br/>3. Document structure valid<br/>4. Domain allowed via trust policy

      alt Validation Success
          Server->>User: Display consent page with client_name
          User->>Server: Approves access
          Server->>Client: Authorization code via redirect_uri
          Client->>Server: Exchange code for token<br/>client_id=https://app.example.com/oauth/metadata.json
          Server-->>Client: Access token
          Client->>Resource: MCP requests with access token
          Resource-->>Client: MCP responses
      else Validation Failure
          Server->>User: Error response<br/>error=invalid_client or invalid_request
      end

      Note over Server: Cache metadata for future requests<br/>(respecting HTTP cache headers)
```

### Client Requirements

* Clients MUST host their metadata document at an HTTPS URL following RFC requirements
* The client_id URL MUST use "https" scheme and contain a path component
* Metadata documents MUST be valid JSON and include at minimum:
  * `client_id`: matching the document URL exactly
  * `client_name`: human-readable name for authorization prompts
  * `redirect_uris`: array of allowed redirect URIs
  * `token_endpoint_auth_method`: "none" for public clients

Note a client can use `private_key_jwt` for a `token_endpoint_auth_method` given the client metadata can provide public key information.

### Server Requirements

* Servers SHOULD fetch metadata documents when encountering URL-formatted client_ids
* Servers MUST validate the fetched document contains matching client_id
* Servers SHOULD cache metadata respecting HTTP headers (max 24 hours recommended)
* Servers MUST validate redirect URIs match those in metadata document

### Discovery

* Servers advertise support via OAuth metadata: `client_id_metadata_document_supported: true`
* Clients detect support and can fallback to DCR or pre-registration if unavailable

Example metadata document:

```json theme={null}
{
  "client_id": "https://app.example.com/oauth/client-metadata.json",
  "client_name": "Example MCP Client",
  "client_uri": "https://app.example.com",
  "logo_uri": "https://app.example.com/logo.png",
  "redirect_uris": [
    "http://127.0.0.1:3000/callback",
    "http://localhost:3000/callback"
  ],
  "grant_types": ["authorization_code"],
  "response_types": ["code"],
  "token_endpoint_auth_method": "none"
}
```

### Integration with Existing MCP Auth

This proposal adds Client ID Metadata Documents as a third registration option alongside pre-registration and DCR. Servers MAY support any combination of these approaches:

* Pre-registration remains unchanged
* DCR remains unchanged
* Client ID Metadata Documents are detected by URL-formatted client_ids, and server support is advertised in OAuth metadata.

## Rationale

### Why This Solves the "No Pre-existing Relationship" Problem

Unlike pre-registration which requires coordination, or DCR which requires servers to manage a registration database, Client ID Metadata Documents provide:

1. **Verifiable Identity**: The HTTPS URL serves as both identifier and trust anchor
2. **No Coordination Needed**: Clients publish metadata, servers consume it
3. **Flexible Trust Policies**: Servers decide their own trust criteria without requiring client changes
4. **Stable Identifiers**: Unlike DCR's ephemeral IDs, URLs are stable and auditable

### Redirect URI Attestation

A key benefit of Client ID Metadata Documents is attestation of redirect URIs:

1. **The metadata document cryptographically binds redirect URIs to the client identity** via HTTPS
2. **Servers can trust that redirect URIs in the metadata are controlled by the client** - not attacker-supplied
3. **This prevents redirect URI manipulation attacks** common with self-asserted registration

### Risks of this approach

#### Risk: Localhost URL Impersonation

A limitation of Client ID Metadata Documents is that they cannot prevent localhost URL impersonation by itself. An attacker can claim to be any client by:

1. Providing the legitimate client's metadata URL as their client_id
2. Binding to the same localhost port the legitimate client uses
3. Intercepting the authorization code when the user approves

This attack is concerning because the server sees the correct metadata
document and the user sees the correct client name, making detection
difficult.

Platform-specific attestations (iOS DeviceCheck, Android
Play Integrity) could address this, but they're not universally available. This
would work by a developer running a backend service that consumes the DeviceCheck / Play Integrity
signatures and returns a JWT usable as the `private_key_jwt` authentication for the `token_endpoint_auth_method`.

A similar approach without requiring platform-specific attestations that still raises the cost of the attack
is possible using JWKS and short-lived JWTs signed by a server-side component hosted by the client developer. This component could use attestation mechanisms other than platform-specific ones to attest to the clients identity, such as the client's standard login flow. Using short lived JWTs reduces the risk of credential compromise and replay, but does not eliminate it
entirely - an attacker could still proxy requests to the legitimate
client's signing endpoint.

Fully mitigating this risk is outside the scope of this proposal. This
proposal has the same risks as DCR does in a localhost redirect scenario.

Servers SHOULD display additional warnings for localhost-only clients.

#### Risk: Server Side Request Forgery (SSRF)

The authorization server takes a URL as input from an unknown client, and then fetches that URL. A malicious client could use this to send non-metadata requests on behalf of the authorization server. An example would be sending a URL corresponding to a private administration endpoint that the authorization server has access to.

This can be prevented by validating the URL's and the IP's those URL's resolve to prior to initiating a fetch request.

#### Risk: Distributed Denial of Service (DDoS)

Similarly, an attacker could try to leverage a pool of authorization servers to perform a denial of service attack on a non-MCP server.

There is not any additional amplification for the fetch request (i.e. the bandwidth from the client to make the request roughly equals the bandwidth of the request sent to the target server), and each authorization server can aggressively cache the result of these metadata fetches, so it is unlikely to be an attractive DDoS vector.

#### Risk: Maturity of referenced specification

The RFC for Client ID Metadata documents is still a draft. It has been implemented by the platform Bluesky, but has not been ratified or very widely adopted outside of that, and may evolve over time. Our intention is to evolve and align with subsequent drafts and any final standard, while minimizing disruption and breakage with existing implementations.

This approach has the risk that there are implementation challenges or flaws in the protocol that have not surfaced yet. However, even though DCR has been ratified, and it also has a number of implementation challenges that developers are facing when trying to use it in an open ecosystem context like MCP. Those challenges are the motivation behind this proposal.

#### Risk: Client implementation burden, especially local clients

This specification requires an additional piece of infrastructure for clients, since they need to host a metadata file behind an HTTPS url. Without this specification, a client could be strictly a desktop application for example.

The burden of hosting this endpoint is expected to be low as hosting a static JSON file is fairly straightforward and most known clients have a webpage advertising their client or providing download links.

#### Risk: Fragmentation of authorization approaches

Authorization for MCP is already challenging to fully implement for clients and servers. Questions about how to do it correctly and best practices are some of the most common in the community. Adding another branch to the authorization flow means this could be even more complicated and fractured, meaning fewer developers succeed in following the specification, and the promise of compatibility and an open ecosystem suffers as a result.

This proposal intends to simplify the story for authorization server and resource server developers by providing a clearer mechanism to trust redirect URIs and less operational overhead. This proposal depends on that simplicity being clearly the better option for most folks, which will drive more adoption and end up being the most supported option. If we do not believe that it is clearly the better option, then we should not adopt this proposal.

This proposal also provides a unified mechanism for both open servers and servers that want to restrict which clients can be used. Alternatives to this proposal require that clients and servers implement different mechanisms for the open and protected use cases.

## Alternatives Considered

1. **Enhanced DCR with Software Statements**: More complex, requires JWKS hosting and JWT signing
2. **Mandatory Pre-registration**: Poor developer and user experience for MCP's distributed ecosystem
3. **Mutual TLS**: Requires trusting a client certificate authority, impractical in an open ecosystem
4. **Status Quo**: Continues current pain points for server implementers

Client ID Metadata document is a strict improvement over DCR for the most common open-ecosystem use case. It can be further extended in the future to better support things like OS-level attestations and jwks_uri's.

## Backward Compatibility

This proposal is fully backward compatible:

* Existing pre-registered clients continue working unchanged
* Existing DCR implementations continue working unchanged
* Servers can adopt Client ID Metadata Documents incrementally
* Clients can detect support and fall back to other methods

## Prototype Implementation

A prototype implementation is available [here](https://github.com/modelcontextprotocol/typescript-sdk/pull/839) demonstrating:

1. Client-side metadata document hosting
2. Server-side metadata fetching and validation
3. Integration with existing MCP OAuth flows
4. Proper error handling and fallback behavior

## Security Implications

1. **Phishing Prevention**: Display client hostname prominently
2. **SSRF Protection**: Validate URLs, limit response size, timeout requests, rate limit outbound requests

### Best Practices

* Only fetch client metadata after authenticating the user
* Implement rate limiting on outbound metadata fetches
* Consider additional warnings for new/unknown/localhost domains
* Log metadata fetch failures for monitoring

## References

* [draft-parecki-oauth-client-id-metadata-document-03](https://www.ietf.org/archive/id/draft-parecki-oauth-client-id-metadata-document-03.txt)
* [OAuth 2.1](https://datatracker.ietf.org/doc/draft-ietf-oauth-v2-1/)
* [RFC 7591 - OAuth 2.0 Dynamic Client Registration](https://www.rfc-editor.org/rfc/rfc7591.html)
* [MCP Specification - Authorization](https://modelcontextprotocol.io/specification/2025-06-18/basic/authorization)
* [Evolving OAuth Client Registration in the Model Context Protocol](https://github.com/modelcontextprotocol/modelcontextprotocol/pull/1027/)