# SEP-994: Shared Communication Practices/Guidelines
Source: https://modelcontextprotocol.io/seps/994-shared-communication-practicesguidelines

Shared Communication Practices/Guidelines

Final

Process

> [!NOTE]
>
> This SEP has reached Final status and is preserved as a historical record of
> the design as accepted. Changes made to the protocol after finalization are
> not reflected here. Refer to the [current
> specification](/specification/latest) and its changelog for authoritative
> requirements.

| Field | Value |
| - | - |
| **SEP** | 994 |
| **Title** | Shared Communication Practices/Guidelines |
| **Status** | Final |
| **Type** | Process |
| **Created** | 2025-07-17 |
| **Author(s)** | [@localden](https://github.com/localden) |
| **Sponsor** | None |
| **PR** | [#1002](https://github.com/modelcontextprotocol/modelcontextprotocol/pull/1002) |

***

## Abstract

This SEP establishes the communication strategy and framework for the Model Context Protocol community. It defines the official channels for contributor communication, guidelines for their use, and processes for decision documentation.

## Motivation

As the MCP community grows, clear communication guidelines are essential for:

* **Consistency**: Ensuring all contributors know where and how to communicate
* **Transparency**: Making project decisions visible and accessible
* **Efficiency**: Directing discussions to the most appropriate channels
* **Security**: Establishing proper processes for handling sensitive issues

## Specification

### Communication Channels

The MCP project uses three primary communication channels:

1. **Discord**: For real-time or ad-hoc discussions among contributors
2. **GitHub Discussions**: For structured, longer-form discussions
3. **GitHub Issues**: For actionable tasks, bug reports, and feature requests

Security-sensitive issues follow a separate process defined in SECURITY.md.

### Discord Guidelines

The Discord server is designed for **MCP contributors** and is not intended for general MCP support.

#### Public Channels (Default)

* Open community engagement and collaborative development
* SDK and tooling development discussions
* Working and Interest Group discussions
* Community onboarding and contribution guidance
* Office hours and maintainer availability

#### Private Channels (Exceptions)

Private channels are reserved for:

* Security incidents (CVEs, protocol vulnerabilities)
* People matters (maintainer discussions, code of conduct)
* Coordination requiring immediate focused response

All technical and governance decisions must be documented publicly in GitHub.

### GitHub Discussions

Used for structured, long-form discussion:

* Project roadmap planning
* Announcements and release communications
* Community polls and consensus-building
* Feature requests with context and rationale

### GitHub Issues

Used for actionable items:

* Bug reports with reproducible steps
* Documentation improvements
* CI/CD and infrastructure issues
* Release tasks and milestone tracking

### Decision Records

All MCP decisions are documented publicly:

* **Technical decisions**: GitHub Issues and SEPs
* **Specification changes**: Changelog on the MCP website
* **Process changes**: Community documentation
* **Governance decisions**: GitHub Issues and SEPs

Decision documentation includes:

* Decision makers
* Background context and motivation
* Options considered
* Rationale for chosen approach
* Implementation steps

## Rationale

This framework balances openness with practicality:

* **Public by default**: Maximizes transparency and community participation
* **Private when necessary**: Protects security and personal matters
* **Channel separation**: Keeps discussions organized and searchable
* **Documentation requirements**: Ensures decisions are preserved and discoverable

## Backward Compatibility

This SEP establishes new processes and does not affect existing protocol functionality.

## Reference Implementation

The communication guidelines are published at: [https://modelcontextprotocol.io/community/communication](https://modelcontextprotocol.io/community/communication)