# Specification Enhancement Proposals (SEPs)
Source: https://modelcontextprotocol.io/seps/index

Index of all MCP Specification Enhancement Proposals

Specification Enhancement Proposals (SEPs) are the primary mechanism for proposing major changes to the Model Context Protocol. Each SEP provides a concise technical specification and rationale for proposed features.

Each SEP is reachable by number at `/seps/<number>` (for example, [/seps/1850](/seps/1850)).

> [card] [Submit a SEP](/community/sep-guidelines)
>
> Learn how to submit your own Specification Enhancement Proposal

## Summary

* **Final**: 45
* **Accepted**: 1

## All SEPs

| SEP | Title | Status | Type | Created |
| - | - | - | - | - |
| [SEP-3415](/seps/3415-events-extension) | Events Extension | Final | Extensions Track | 2026-10-05 |
| [SEP-3398](/seps/3398-release-cycle-updates) | Release Cycle Updates | Accepted | Process | 2026-09-17 |
| [SEP-3392](/seps/3392-extension-lifecycle) | Extension Lifecycle | Final | Process | 2026-09-25 |
| [SEP-2663](/seps/2663-tasks-extension) | Tasks Extension | Final | Extensions Track | 2026-04-27 |
| [SEP-2640](/seps/2640-skills-extension) | Skills Extension | Final | Extensions Track | 2026-04-23 |
| [SEP-2596](/seps/2596-spec-feature-lifecycle-and-deprecation) | Specification Feature Lifecycle and Deprecation Policy | Final | Process | 2026-04-17 |
| [SEP-2577](/seps/2577-deprecate-roots-sampling-and-logging) | Deprecate Roots, Sampling, and Logging | Final | Standards Track | 2026-04-14 |
| [SEP-2575](/seps/2575-stateless-mcp) | Make MCP Stateless | Final | Standards Track | 2025-06-18 |
| [SEP-2567](/seps/2567-sessionless-mcp) | Sessionless MCP via Explicit State Handles | Final | Standards Track | 2026-03-11 |
| [SEP-2549](/seps/2549-TTL-for-list-results) | TTL for List Results | Final | Standards Track | 2026-04-09 |
| [SEP-2484](/seps/2484-conformance-tests-required-for-final-seps) | Require Conformance Tests for Standards Track SEPs to Reach Final Status | Final | Process | 2026-03-27 |
| [SEP-2468](/seps/2468-recommend-issuer-claim-for-auth) | Recommend Issuer (iss) Parameter in MCP Auth Responses | Final | Standards Track | 2026-03-25 |
| [SEP-2322](/seps/2322-MRTR) | Multi Round-Trip Requests | Final | Standards Track | 2026-02-03 |
| [SEP-2260](/seps/2260-Require-Server-requests-to-be-associated-with-Client-requests) | Require Server requests to be associated with a Client request. | Final | Standards Track | 2026-02-16 |
| [SEP-2243](/seps/2243-http-standardization) | HTTP Header Standardization for Streamable HTTP Transport | Final | Standards Track | 2026-02-04 |
| [SEP-2207](/seps/2207-oidc-refresh-token-guidance) | OIDC-Flavored Refresh Token Guidance | Final | Standards Track | 2026-02-04 |
| [SEP-2164](/seps/2164-resource-not-found-error) | Standardize Resource Not Found Error Code | Final | Standards Track | 2026-01-28 |
| [SEP-2149](/seps/2149-working-group-charter-template) | MCP Group Governance and Charter Template | Final | Process | 2025-01-15 |
| [SEP-2148](/seps/2148-contributor-ladder) | MCP Contributor Ladder | Final | Process | 2026-01-15 |
| [SEP-2133](/seps/2133-extensions) | Extensions | Final | Standards Track | 2025-01-21 |
| [SEP-2127](/seps/2127-mcp-server-cards) | MCP Server Cards - HTTP Server Discovery | Final | Extensions Track | 2026-01-21 |
| [SEP-2106](/seps/2106-json-schema-2020-12) | Tools `inputSchema` & `outputSchema` Conform to JSON Schema 2020-12 | Final | Standards Track | 2026-01-06 |
| [SEP-2085](/seps/2085-governance-succession-and-amendment) | Governance Succession and Amendment Procedures | Final | Process | 2025-12-05 |
| [SEP-1865](/seps/1865-mcp-apps-interactive-user-interfaces-for-mcp) | MCP Apps - Interactive User Interfaces for MCP | Final | Extensions Track | 2025-11-21 |
| [SEP-1850](/seps/1850-pr-based-sep-workflow) | PR-Based SEP Workflow | Final | Process | 2025-11-20 |
| [SEP-1730](/seps/1730-sdks-tiering-system) | SDKs Tiering System | Final | Standards Track | 2025-10-29 |
| [SEP-1699](/seps/1699-support-sse-polling-via-server-side-disconnect) | Support SSE polling via server-side disconnect | Final | Standards Track | 2025-10-22 |
| [SEP-1686](/seps/1686-tasks) | Tasks | Final | Standards Track | 2025-10-20 |
| [SEP-1613](/seps/1613-establish-json-schema-2020-12-as-default-dialect-f) | Establish JSON Schema 2020-12 as Default Dialect for MCP | Final | Standards Track | 2025-10-06 |
| [SEP-1577](/seps/1577--sampling-with-tools) | Sampling With Tools | Final | Standards Track | 2025-09-30 |
| [SEP-1330](/seps/1330-elicitation-enum-schema-improvements-and-standards) | Elicitation Enum Schema Improvements and Standards Compliance | Final | Standards Track | 2025-08-11 |
| [SEP-1319](/seps/1319-decouple-request-payload-from-rpc-methods-definiti) | Decouple Request Payload from RPC Methods Definition | Final | Standards Track | 2025-08-08 |
| [SEP-1303](/seps/1303-input-validation-errors-as-tool-execution-errors) | Input Validation Errors as Tool Execution Errors | Final | Standards Track | 2025-08-05 |
| [SEP-1302](/seps/1302-formalize-working-groups-and-interest-groups-in-mc) | Formalize Working Groups and Interest Groups in MCP Governance | Final | Standards Track | 2025-08-05 |
| [SEP-1046](/seps/1046-support-oauth-client-credentials-flow-in-authoriza) | Support OAuth client credentials flow in authorization | Final | Standards Track | 2025-07-23 |
| [SEP-1036](/seps/1036-url-mode-elicitation-for-secure-out-of-band-intera) | URL Mode Elicitation for secure out-of-band interactions | Final | Standards Track | 2025-07-22 |
| [SEP-1034](/seps/1034--support-default-values-for-all-primitive-types-in) | Support default values for all primitive types in elicitation schemas | Final | Standards Track | 2025-07-22 |
| [SEP-1024](/seps/1024-mcp-client-security-requirements-for-local-server-) | MCP Client Security Requirements for Local Server Installation | Final | Standards Track | 2025-07-22 |
| [SEP-994](/seps/994-shared-communication-practicesguidelines) | Shared Communication Practices/Guidelines | Final | Process | 2025-07-17 |
| [SEP-991](/seps/991-enable-url-based-client-registration-using-oauth-c) | Enable URL-based Client Registration using OAuth Client ID Metadata Documents | Final | Standards Track | 2025-07-07 |
| [SEP-990](/seps/990-enable-enterprise-idp-policy-controls-during-mcp-o) | Enable enterprise IdP policy controls during MCP OAuth flows | Final | Standards Track | 2025-06-04 |
| [SEP-986](/seps/986-specify-format-for-tool-names) | Specify Format for Tool Names | Final | Standards Track | 2025-07-16 |
| [SEP-985](/seps/985-align-oauth-20-protected-resource-metadata-with-rf) | Align OAuth 2.0 Protected Resource Metadata with RFC 9728 | Final | Standards Track | 2025-07-16 |
| [SEP-973](/seps/973-expose-additional-metadata-for-implementations-res) | Expose additional metadata for Implementations, Resources, Tools and Prompts | Final | Standards Track | 2025-07-15 |
| [SEP-932](/seps/932-model-context-protocol-governance) | Model Context Protocol Governance | Final | Process | 2025-07-08 |
| [SEP-414](/seps/414-request-meta) | Document OpenTelemetry Trace Context Propagation Conventions | Final | Standards Track | 2025-04-25 |

## SEP Status Definitions

| Status | Definition |
| - | - |
| Draft | SEP proposal with a sponsor, undergoing informal review |
| In-Review | SEP proposal ready for formal review by Core Maintainers |
| Accepted | SEP accepted, awaiting reference implementation |
| Final | SEP finalized with reference implementation complete |
| Rejected | SEP rejected by Core Maintainers |
| Withdrawn | SEP withdrawn by the author |
| Superseded | SEP replaced by a newer SEP |
| Dormant | SEP without a sponsor, closed after 6 months |