# SEP-1302: Formalize Working Groups and Interest Groups in MCP Governance
Source: https://modelcontextprotocol.io/seps/1302-formalize-working-groups-and-interest-groups-in-mc

Formalize Working Groups and Interest Groups in MCP Governance

Final

Standards Track

> [!NOTE]
>
> This SEP has reached Final status and is preserved as a historical record of
> the design as accepted. Changes made to the protocol after finalization are
> not reflected here. Refer to the [current
> specification](/specification/latest) and its changelog for authoritative
> requirements.

| Field | Value |
| - | - |
| **SEP** | 1302 |
| **Title** | Formalize Working Groups and Interest Groups in MCP Governance |
| **Status** | Final |
| **Type** | Standards Track |
| **Created** | 2025-08-05 |
| **Author(s)** | tadasant |
| **Sponsor** | None |
| **PR** | [#1302](https://github.com/modelcontextprotocol/modelcontextprotocol/pull/1302) |

***

## Abstract

*A short (\~200 word) description of the technical issue being addressed.*

In [SEP-994](https://github.com/modelcontextprotocol/modelcontextprotocol/pull/1002), we introduced a notion of “Working Groups” and “Interest Groups” that facilitate MCP sub-communities for discussion and collaboration. This SEP aims to formally define those two terms: what they are meant to achieve, how groups can be created, how they are governed, and how they can be retired.

Interest Groups work to define *problems* that MCP should solve by facilitating *discussions*, while Working Groups push forward specific *solutions* by collaboratively producing *deliverables* (in the form of SEPs or community-owned implementations of the specification). Interest Group input is a welcome (but not required) justification for creation of a Working Group. Interest Group or Working Group input is collectively a welcome (but not required) input into a SEP.

## Motivation

*The motivation should clearly explain why the existing protocol specification is inadequate to address the problem that the SEP solves.*

The community has already been self-organizing into several disparate systems for these collaborative groups:

* The Steering group has had a long-standing practice of managing a handful of collaborative groups through Discord channels (e.g. security, auth, agents). See [bottom of MAINTAINERS.md](https://github.com/modelcontextprotocol/modelcontextprotocol/blob/main/MAINTAINERS.md).
* The “CWG Discord” has had a [semi-formal process](https://github.com/modelcontextprotocol-community/working-groups) for pushing equivalent grassroots initiatives, mostly in pursuit of creating artifacts for SEP consideration (e.g. hosting, UI, tool-interfaces, search-tools)

With SEP-994 resulting in the merging of the Discord communities, we have a need to:

* Merge the existing initiatives into one unified approach, so when we reference “working group” or “interest group”, everyone knows what that means and what kind of weight the reference might carry
* Standardize a process around the creation (and eventual retirement) of such groups
* Properly distinguish between “working” and “interest” groups; the CWG experience has shown two very different motivations for starting a group worth treating with different expectations and lifecycle. Put succinctly, “interest” groups are about brainstorming possible *problems*, and “working” groups are about pushing forward specific *solutions*.

These groups exist to:

* **Facilitate high signal spaces for discussion** such that those opting into notifications and meetings feel most content is relevant to them and they can meaningfully contribute their experience and learn from others
* **Create norms, expectations, and single points of involved leadership** around making collaborative progress towards concrete deliverables that help evolve MCP

It will also form the foundation for cross-group initiatives, such as maintaining a calendar of live meetings.

## Specification

*The technical specification should describe the syntax and semantics of any new protocol feature. The specification should be detailed enough to allow competing, interoperable implementations. A PR with the changes to the specification should be provided.*

### Interest Groups (IG) \[Problems]

**Goal**: facilitate discussion and knowledge-sharing among MCP community members with similar interests surrounding some MCP sub-topic or context. The focus is on collecting *problems* that may or may not be worth solving with SEPs or other community artifacts.

**Expectations**:

* At least one substantive thread / conversation per month
* AND/OR a live meeting attended by 3+ unaffiliated individuals

**Examples**:

* Security in MCP (currently: #security)
* Auth in MCP (currently: #auth)
* Using MCP in an internal enterprise setting (currently: #enterprise-wg)
* Tooling and practices surrounding hosting MCP servers (currently: #hosting-wg)
* Tooling and practices surrounding implementing MCP clients (currently: #client-implementors)

**Lifecycle**:

* Creation begins by filling out a template in #wg-ig-group-creation Discord channel
* A community moderator will review and call for a vote in the (private) #community-moderators Discord channel. Majority positive vote by members over a 72h period approves creation of the group. Can be reversed at any time (e.g. after more input comes in). Core and lead maintainers can veto.
* Facilitator(s) and Maintainer(s) responsible for organizing IG into meeting expectations
  * Facilitator is an informal role responsible for shepherding or speaking for a group
  * Maintainer is an official representative from the MCP steering group (not required for every group to have this)
* IG is retired only when community moderators or core+ maintainers decide it is not meeting expectations
  * This means successful IG’s will live on in perpetuity

**Creation Template**:

* Facilitator(s)
* Maintainer(s) (optional)
* Flag potential overlap with other IG’s
* How this IG differentiates itself from the related IG’s
* First topic you want to discuss

There is no requirement to be part of an IG to start a WG, or even to start a SEP. However, forming consensus in IG’s to support justifying the creation of a WG is often a good idea. Similarly, citing IG or WG support of a SEP helps the SEP as well.

### Working Groups (WG) \[Solutions]

**Goal**: facilitate MCP community collaboration on a specific SEP, themed series of SEPs, or officially endorsed Project.

**Expectations**:

* Minimum monthly progress towards at least one SEP or spec-related implementation OR holds maintenance responsibilities for a Project
* Facilitator(s) is/are responsible for fielding status update requests by community moderators or maintainers

**Examples**:

* Registry
* Inspector
* Tool Filtering
* Server Identity

**Lifecycle**:

* Creation begins by filling out a template in #wg-ig-group-creation Discord channel
* A community moderator will review and call for a vote in the (private) #community-moderators Discord channel. Majority positive vote by members over a 72h period approves creation of the group. Can be reversed at any time (e.g. after more input comes in). Core and lead maintainers can veto.
* Facilitator(s) and Maintainer(s) responsible for organizing WG into meeting expectations
  * Facilitator is an informal role responsible for shepherding or speaking for a group
  * Maintainer is an official representative from the MCP steering group (not required for every group to have this)
* WG is retired when either:
  * Community moderators or core+ maintainers decide it is not meeting expectations
  * The WG does not have a WIP Issue/PR for at least a month, or has completed all Issues/PRs it intends to pursue.

**Creation Template**:

* Facilitator(s)
* Maintainer(s) (optional)
* Explanation of interest/use cases (ideally from an IG but can come from anywhere)
* First Issue/PR/SEP you intend to procure

### WG/IG Facilitators

A “Facilitator” role in a WG or IG does *not* result in a [maintainership role](https://github.com/modelcontextprotocol/modelcontextprotocol/blob/main/MAINTAINERS.md) across the MCP organization. It is an informal role into which anyone can self-nominate, responsible for helping shepherd discussions and collaboration within the group.

Core Maintainers reserve the right to modify the list of Facilitators and Maintainers for any WG/IG at any time.

PR for the changes to our documentation we'd want to enact this SEP: [https://github.com/modelcontextprotocol/modelcontextprotocol/pull/1350](https://github.com/modelcontextprotocol/modelcontextprotocol/pull/1350)

## Rationale

*The rationale explains why particular design decisions were made. It should describe alternate designs that were considered and related work. The rationale should provide evidence of consensus within the community and discuss important objections or concerns raised during discussion.*

The design above comes from experience in facilitating the creation of + observing the behavior of informal “Community Working Groups” in the CWG Discord, and leading one of / participating in / observing the “Steering Committee Working Groups”. While the Steering WG’s were usually informally created by Lead Maintainers, the CWG Discord had a lightweight WG-creation process that involved similar steps to the proposal above (community members would propose WG’s in #working-group-ideation, and moderators would create channels from that collaboration).

As precedent, the WG and IG concepts here are similar to W3C’s notion of [Working Groups](https://www.w3.org/groups/wg/) and [Interest Groups](https://www.w3.org/groups/ig/).

### Considerations

In proposing the WG/IG design, we took the following into consideration:

#### Clear on-ramp for community involvement

A very common question for folks looking to invest in the MCP ecosystem is, "how do I get involved?"

These IG and WG abstractions help provide an elegant on-ramp:

1. Join the Discord, follow the conversation in IGs relevant to you. Attend live calls. Participate.
2. Offer to facilitate calls. Contribute your use cases in SEP proposals and other work.
3. When you're comfortable contributing to deliverables, jump in to contribute to WG work.
4. Do this for a period of time, get noticed by WG maintainers to get nominated as a new maintainer.

#### Minimal changes to existing governance structure

We did not want this change to introduce new elections, appointments, or other notions of leadership. We leverage community moderators to thumbs-up creation of new groups, allow core maintainers to veto, maintainership status stays unchanged, and the notion of "facilitator" is new but self-nominated, so does not introduce any new governance processes.

#### Alignment with current status quo

There is a clear "migration" path for the existing "CWG" working groups and Steering working groups - just a matter of sorting out what is "working" vs. "interest", but functionally this proposal stays out of the way of changing anything that has been working within each group's existing structure.

#### Nature of requests for gathering spaces

It has been clear from the requests to CWG that some groups form with a motivation to collaborate on some deliverable (e.g. `search-tools`), and others form due to common interests and a want for sub-community but not yet specific deliverables (e.g. `enterprise`). Hence, we separate the motivations into Working Groups vs. Interest Groups.

#### Potential for overlap in scope

In the requests for new group spaces, it is sometimes non-obvious why a new one needs to exist. For example, the stated motivation for `enterprise` at times sounded like it may just be another flavor of `hosting`. We ultimately settled on a distinction that made it clear one was not a direct subset of the other, but the concern of making clear boundaries between groups (and letting community moderators / maintainers centralize the decision-making around "what are the right layers of abstraction") is what led to the questions in the creation templates around e.g. "flag potential overlap with other IG’s".

#### Path to retiring stale groups

Many working groups in the old CWG and Steering models have gone stale since creation. They serve no real purpose and should be retired. For this, we introduce the formal concept of facilitators and optional maintainers in groups; and the community moderator right to retire them. By having at least informal leadership in place per group, a moderator can easily make the decision to retire a group if everyone is in agreement to proceed.

### Alternatives Considered

#### Hierarchy between IGs and WGs

We considered *requiring* that WGs be owned or spawned by a "sponsor" IG, for the purpose of more clearly exhibiting a progression of ideas to the community; but decided against this requiring to avoid adding a new layer of governance and alignment with how the less formal groups works today.

#### A single WG concept (instead of both WG and IG)

There has been regular tension in both CWG and the Steering group around the question of "is XYZ really a working group? how will maintainership work?" By making IG's explicitly discussion-oriented and maintainership involvement optional, we create a space to drive those discussions without requiring some formal expectation of deliverables like we might in a well-defined WG.

#### Free-for-all WG/IG creation process

While very community-driven, the concern of group overlap would quickly fragment the conversations and collaboration to an untenable level; we need a centralized point of discernment here.

## Backward Compatibility

*All SEPs that introduce backward incompatibilities must include a section describing these incompatibilities and their severity. The SEP must explain how the author proposes to deal with these incompatibilities.*

There is no major change suggested in the day to day of existing groups - the expectations laid out of IGs and WGs are easily met by existing active groups as long as they keep doing as they are doing.

A migration path for all groups is laid out below.

## Reference Implementation

*The reference implementation must be completed before any SEP is given status “Final”, but it need not be completed before the SEP is accepted. While there is merit to the approach of reaching consensus on the specification and rationale before writing code, the principle of “rough consensus and running code” is still useful when it comes to resolving many discussions of protocol details.*

The below is the suggested migration path for each group. "Migration" just involves acknowledgement of this SEP and the expectations of each group, plus methodology for possible eventual retirement (or immediate retirement, in some cases).

After this SEP is approved, we can ping each of the groups to confirm they are on board with the migration plan.

### Steering Working Groups

* All official SDK groups --> Working Groups
* Registry --> Working Group
* Documentation --> Working Group
* Inspector --> Working Group
* Auth --> Interest Group + some WGs: client-registration, improve-devx, profiles, tool-scopes
* Agents --> Working Group \[Long Running / Async Tool Calls; unless we want an Agents IG on top of that?]
* Connection Lifetime --> Retire
* Streaming --> Retire
* Spec Compliance --> Retire (good idea but stale; would be good for someone to spearhead a new Working Group)
* Security --> Interest Group (perhaps with Security Best Practices WG?)
* Transports --> Interest Group
* Server Identity --> Working Group
* Governance --> Working Group (or Retire if no more work here?)

### Community Working Groups

* agent-comms --> Retire
* enterprise --> Interest Group (request a proposal to start)
* hosting --> Interest Group (request a proposal to start)
* load-balancing --> Retire
* model-awareness --> Working Group (request a proposal to start)
* search-tools (tool-filtering) --> Working Group
* server-identity --> merge with Steering equivalent
* security --> merge with Steering equivalent
* server-identity --> merge with Steering equivalent
* tool-interfaces --> Retire
* ui --> Interest Group
* schema-validation --> Retire (same as Steering equivalent)