# SEP-1303: Input Validation Errors as Tool Execution Errors
Source: https://modelcontextprotocol.io/seps/1303-input-validation-errors-as-tool-execution-errors

Input Validation Errors as Tool Execution Errors

Final

Standards Track

> [!NOTE]
>
> This SEP has reached Final status and is preserved as a historical record of
> the design as accepted. Changes made to the protocol after finalization are
> not reflected here. Refer to the [current
> specification](/specification/latest) and its changelog for authoritative
> requirements.

| Field | Value |
| - | - |
| **SEP** | 1303 |
| **Title** | Input Validation Errors as Tool Execution Errors |
| **Status** | Final |
| **Type** | Standards Track |
| **Created** | 2025-08-05 |
| **Author(s)** | [@fredericbarthelet](https://github.com/fredericbarthelet) |
| **Sponsor** | None |
| **PR** | [#1303](https://github.com/modelcontextprotocol/modelcontextprotocol/pull/1303) |

***

## Abstract

This SEP proposes treating tools input validation errors as Tool Execution Errors rather than Protocol Errors. This change would enable language models to receive validation error feedback in their context window, allowing them to self-correct and successfully complete tasks without human intervention, significantly improving task completion rate.

## Motivation

Language models can learn from tool input validation error messages and retry a tools/call with corrected parameters accordingly, but only if they receive the error feedback in their context window. Protocol Errors are catch at the application level by the MCP Client. Only Tool Execution Errors are forwarded back to the model as JSON-RPC responses. With the current specifications, models cannot see these error messages and thus cannot self-correct, leading to repeated failures and poor user experiences.

### Problem Statement

Consider a flight booking tool that validates departure dates using the following `zod` validation schema:

```typescript theme={null}
departureDate: z.string()
  .regex(/^\d{2}\/\d{2}\/\d{4}$/, "date must be in dd/mm/yyyy format")
  .superRefine((dateStr, ctx) => {
    const date = parseDateFr(dateStr);
    if (date.getTime() < Date.now()) {
      ctx.addIssue({
        code: z.ZodIssueCode.custom,
        message:
          "Dates must be in the future. Current date is " +
          formatDateFr(new Date()),
      });
    }
    return true;
  })
  .describe("Departure date in dd/mm/yyyy format");
```

Tool expected input JSON schema can only describe the regex statement. The actual programmatic check that the date is in the past cannot be expressed here as JSON schema.
Even when a model provides a syntactically correct date that passes JSON schema validation, there is no guarantee it will be in the future. When a validation error is raised and returned as a Protocol Error:

1. The model doesn't receive the error message explaining why the date was rejected
2. The model repeats the same mistake multiple times (e.g., Cursor typically consistently sends dates in 2024 when the user only specify day and month or relative date and repeats the same tools/call request 3 times without getting any information as to why the tools call fails)
3. The task fails despite the model being capable of correcting itself if given proper feedback
4. Users experience frustration and must manually intervene

### Benefits of This Proposal

1. **Higher Task Completion Rates**: Models can self-correct validation errors without human intervention
2. **Better User Experience**: Reduced failures and faster task completion
3. **Leverages Model Capabilities**: Modern LLMs excel at understanding and responding to error messages
4. **Reduced API Calls**: Fewer retry attempts as models correct themselves on the first error

## Specification

### Current Behavior

The [tool errors specification](https://modelcontextprotocol.io/specification/2025-06-18/server/tools#error-handling) currently provides ambiguous guidance:

* "Invalid arguments" should be treated as Protocol Error
* "Invalid input data" should be treated as Tool Execution Error

This ambiguity leads to inconsistent implementations where valuable error feedback is lost.

### Proposed Change

Clarify the specification with the following changes:

1. Removes the "invalid argument" category from **Protocol Errors**.
2. **Tool Execution Errors** should be used for all tool argument validation failures (merging `invalid argument` and `invalid input data` under a new `input validation errors` category)

### Specification Text Changes

Update the error handling section to include:

```
## Error Handling

Tools use two error reporting mechanisms:

1. **Protocol Errors**: Standard JSON-RPC errors for issues like:

   - Unknown tools
   - Server errors

2. **Tool Execution Errors**: Reported in tool results with `isError: true`:
   - API failures
   - Input validation errors
   - Business logic errors
```

## Implementation

### Before (Protocol Error)

```typescript theme={null}
// Model submits past date
request: {
  ...
  method: "tools/call",
  params: {
    name: "book_flight",
    arguments: {
      departureDate: "12/12/2024"  // Past date
    }
  }
}

// Server returns Protocol Error
response: {
  ...
  error: {
    code: -32602,
    message: "Invalid params"
  }
}

// Model retries blindly with another past date
// This cycle repeats until failure
```

### After (Tool Execution Error)

```typescript theme={null}
// Model submits past date
request: {
  ...
  method: "tools/call",
  params: {
    name: "book_flight",
    arguments: {
      departureDate: "12/12/2024"  // Past date
    }
  }
}

// Server returns Tool Execution Error (visible to model)
response: {
  ...
  "result": {
    "content": [
      {
        "type": "text",
        "text": "Dates must be in the future. Current date is 08/08/2025"
      }
    ],
    "isError": true
  }
}

// Model understands the error and corrects itself
request: {
  method: "tools/call",
  params: {
    name: "book_flight",
    arguments: {
      departureDate: "12/12/2025"  // Future date
    }
  }
}
```

## Backwards Compatibility

This change is backwards compatible as it:

* Does not alter the protocol structure
* Only clarifies existing ambiguous behavior
* Maintains all existing error types and formats
* Improves behavior without breaking existing implementations

Servers implementing the clarified behavior will provide better model self-recovery while continuing to work with all existing clients.

## References

* [MCP Tools Error Handling Specification](https://modelcontextprotocol.io/specification/2025-06-18/server/tools#error-handling)
* [Better MCP tools/call Error Responses: Help Your AI Recover Gracefully](https://dev.to/alpic/better-mcp-toolscall-error-responses-help-your-ai-recover-gracefully-15c7)
* Related Issue: [https://github.com/modelcontextprotocol/typescript-sdk/pull/824](https://github.com/modelcontextprotocol/typescript-sdk/pull/824)