# SEP-1319: Decouple Request Payload from RPC Methods Definition
Source: https://modelcontextprotocol.io/seps/1319-decouple-request-payload-from-rpc-methods-definiti

Decouple Request Payload from RPC Methods Definition

Final

Standards Track

> [!NOTE]
>
> This SEP has reached Final status and is preserved as a historical record of
> the design as accepted. Changes made to the protocol after finalization are
> not reflected here. Refer to the [current
> specification](/specification/latest) and its changelog for authoritative
> requirements.

| Field | Value |
| - | - |
| **SEP** | 1319 |
| **Title** | Decouple Request Payload from RPC Methods Definition |
| **Status** | Final |
| **Type** | Standards Track |
| **Created** | 2025-08-08 |
| **Author(s)** | [@kurtisvg](https://github.com/kurtisvg) |
| **Sponsor** | None |
| **PR** | [#1319](https://github.com/modelcontextprotocol/modelcontextprotocol/pull/1319) |

***

## Abstract

This SEP proposes a structural refactoring of the Model Context Protocol (MCP) specification. The core change is to define payload of requests (e.g., CallToolRequest) as independent definitions and have the RPC method definitions refer to these models. This decouples the definition of the data payload from the definition of the remote procedure that transports it, leading to a clearer, more modular, and more maintainable specification.

## Motivation

The current MCP specification tightly couples the data payload of a request with the JSON-RPC method that transports it. This design presents several challenges:

* **Reduced Clarity:** It forces developers to mentally parse the JSON-RPC transport structure just to understand the core data being exchanged. This increases cognitive load and makes the specification difficult to read and implement correctly.
* **Hindered Maintainability:** Defining data structures inline prevents their reuse across different methods, leading to redundancy and making future updates to the protocol more complex and error-prone.
* **Tightly Coupled to JSON-RPC:** Most critically, this tight coupling to JSON-RPC is the primary blocker for defining bindings for other transport protocols. To support transports like **gRPC** (which is currently a [popular ask from the community](https://github.com/modelcontextprotocol/modelcontextprotocol/issues/966)), a transport-agnostic definition of its request and response messages. The current structure makes this practically impossible.

By refactoring the specification to separate the data model (the "what") from the RPC method (the "how"), this proposal will create a clearer, more modular specification. This change will immediately improve the developer experience and, most importantly, pave the way for the future evolution of MCP across multiple transports.

## Specification

The proposal introduces the following principle: All data structures used as parameters (params) or results (result) for RPC methods should be defined as standalone, named schemas. The RPC method definitions will then use references to these schemas.

### Current Approach (Inline Definition):

The RPC method definition contains the full structure of its parameters and results.

```ts theme={null}
export interface CallToolRequest extends Request {
  method: "tools/call";
  params: {
    name: string;
    arguments?: { [key: string]: unknown };
  };
}
```

### Proposed Approach (Decoupled Definition):

First, the data models for the request and response are defined as top-level schemas.

```ts theme={null}
/**
 * Parameters for a `tools/call` request.
 *
 * @category tools/call
 */
export interface CallToolRequestParams extends RequestParams {
  name: string;
  arguments?: { [key: string]: unknown };
}
```

Then, the RPC method definition becomes much simpler, merely referring to these models.

```ts theme={null}
export interface CallToolRequest extends Request {
  method: "tools/call";
  params: CallToolRequestParams;
}
```

## Rationale

The proposed solution—separating payload definitions from the RPC method—was chosen as the most direct and non-disruptive path to achieving the goals outlined in the motivation.

This approach establishes a clear architectural boundary between two distinct concerns:

1. **The Data Layer:** The transport-agnostic payload definition (e.g., `CallToolRequestParams`), which represents the core information being exchanged.
2. **The Transport Layer:** The protocol-specific wrapper (e.g., the JSON-RPC `CallToolRequest` object), which describes how the data is sent.

This architectural separation is superior to maintaining separate, parallel specifications for each transport (e.g., one for JSON-RPC, another for gRPC), which would introduce significant maintenance overhead and risk inconsistencies.

Crucially, this design refactors the specification document itself but intentionally **leaves the on-the-wire format unchanged**. This makes the proposal fully backward-compatible, requiring no changes from existing, compliant clients and servers. In short, this change is a strategic, foundational improvement that enables future growth without penalizing the current ecosystem.

## Backward Compatibility

This proposal is a **non-breaking change** for existing implementations. It is a refactoring of the *specification document itself* and does not alter the on-the-wire JSON format of the protocol messages. A client or server that is compliant with the old specification structure will remain compliant with the new one, as the resulting JSON payloads are identical.

The primary impact is on developers who read the specification and on tools that parse the specification to generate code or documentation.