# SEP-1330: Elicitation Enum Schema Improvements and Standards Compliance
Source: https://modelcontextprotocol.io/seps/1330-elicitation-enum-schema-improvements-and-standards

Elicitation Enum Schema Improvements and Standards Compliance

Final

Standards Track

> [!NOTE]
>
> This SEP has reached Final status and is preserved as a historical record of
> the design as accepted. Changes made to the protocol after finalization are
> not reflected here. Refer to the [current
> specification](/specification/latest) and its changelog for authoritative
> requirements.

| Field | Value |
| - | - |
| **SEP** | 1330 |
| **Title** | Elicitation Enum Schema Improvements and Standards Compliance |
| **Status** | Final |
| **Type** | Standards Track |
| **Created** | 2025-08-11 |
| **Author(s)** | chughtapan |
| **Sponsor** | None |
| **PR** | [#1330](https://github.com/modelcontextprotocol/modelcontextprotocol/pull/1330) |

***

## Abstract

This SEP proposes improvements to enum schema definitions in MCP, deprecating the non-standard `enumNames` property in favor of JSON Schema-compliant patterns, and introducing additional support for multi-select enum schemas in addition to single choice schemas. The new schemas have been validated against the JSON specification.

**Schema Changes:** [https://github.com/modelcontextprotocol/modelcontextprotocol/pull/1148](https://github.com/modelcontextprotocol/modelcontextprotocol/pull/1148)
Typescript SDK Changes: [https://github.com/modelcontextprotocol/typescript-sdk/pull/1077](https://github.com/modelcontextprotocol/typescript-sdk/pull/1077)
Python SDK Changes: [https://github.com/modelcontextprotocol/python-sdk/pull/1246](https://github.com/modelcontextprotocol/python-sdk/pull/1246)
**Client Implementation:** [https://github.com/evalstate/fast-agent/pull/324/files](https://github.com/evalstate/fast-agent/pull/324/files)
**Working Demo:** [https://asciinema.org/a/anBvJdqEmTjw0JkKYOooQa5Ta](https://asciinema.org/a/anBvJdqEmTjw0JkKYOooQa5Ta)

## Motivation

The existing schema for enums uses a non-standard approach to adding titles to enumerated values. It also limits use of enums in Elicitation (and any other schema object that should adopt `EnumSchema` in the future) to a single selection model. It is a common pattern to ask the user to select multiple entries. In the UI, this amounts to the difference between using checkboxes or radio buttons.

For these reasons, we propose the following non-breaking minor improvements to the `EnumSchema` for improving user and developer experience.

* Keep the existing `EnumSchema` as "Legacy"
  * It uses a non-standard approach for adding titles to enumerated values
  * Mark it as Legacy but still support it for now.
  * As per @dsp-ant When we have a proper deprecation strategy, we'll mark it deprecated
* Introduce the distinction between Untitled and Titled enums.
  * If the enumerated values are sufficient, no separate title need be specified for each value.
  * If the enumerated values are not optimal for display, a title may be specified for each value.
* Introduce the distinction between Single and Multi-select enums.
  * If only one value can be selected, a Single select schema can be used
  * If more than one value can be selected, a Multi-select schema can be used
* In `ElicitResponse`, add array as an `additionalProperty` type
  * Allows multiple selection of enumerated values to be returned to the server

## Specification

### 1. Mark Current `EnumSchema` with Non-Standard `enumNames` Property as "Legacy"

The current MCP specification uses a non-standard `enumNames` property for providing display names for enum values. We propose to mark `enumNames` property as legacy, suggest using `TitledSingleSelectEnum`, a standards compliant enum type we define below.

```typescript theme={null}
// Continue to support the current EnumSchema as Legacy

/**
 * Legacy: Use TitledSingleSelectEnumSchema instead.
 * This interface will be removed in a future version.
 */
export interface LegacyEnumSchema {
  type: "string";
  title?: string;
  description?: string;
  enum: string[];
  enumNames?: string[]; // Titles for enum values (non-standard, legacy)
}
```

### 2. Define Single Selection Enums (with Titled and Untitled varieties)

Enums may or may not need titles. The enumerated values may be human readable and fine for display. In which case an untitled implementation using the JSON Schema keyword `enum` is simpler. Adding titles requires the `enum` array to be replaced with an array of objects using `const` and `title`.

```typescript theme={null}
// Single select enum without titles
export type UntitledSingleSelectEnumSchema = {
  type: "string";
  title?: string;
  description?: string;
  enum: string[]; // Plain enum without titles
};

// Single select enum with titles
export type TitledSingleSelectEnumSchema = {
  type: "string";
  title?: string;
  description?: string;
  oneOf: Array<{
    const: string; // Enum value
    title: string; // Display name for enum value
  }>;
};

// Combined single selection enumeration
export type SingleSelectEnumSchema =
  UntitledSingleSelectEnumSchema | TitledSingleSelectEnumSchema;
```

### 3. Introduce Multiple Selection Enums (with Titled and Untitled varieties)

While elicitation does not support arbitrary JSON types like arrays and objects so clients can display the selection choice easily, multiple selection enumerations can be easily implemented.

```typescript theme={null}
// Multiple select enums without titles
export type UntitledMultiSelectEnumSchema = {
  type: "array";
  title?: string;
  description?: string;
  minItems?: number; // Minimum number of items to choose
  maxItems?: number; // Maximum number of items to choose
  items: {
    type: "string";
    enum: string[]; // Plain enum without titles
  };
};

// Multiple select enums with titles
export type TitledMultiSelectEnumSchema = {
  type: "array";
  title?: string;
  description?: string;
  minItems?: number; // Minimum number of items to choose
  maxItems?: number; // Maximum number of items to choose
  items: {
    oneOf: Array<{
      const: string; // Enum value
      title: string; // Display name for enum value
    }>;
  };
};

// Combined Multiple select enumeration
export type MultiSelectEnumSchema =
  UntitledMultiSelectEnumSchema | TitledMultiSelectEnumSchema;
```

### 4. Combine All Varieties as `EnumSchema`

The final `EnumSchema` rolls up the legacy, multi-select, and single-select schemas as one, defined as:

```typescript theme={null}
// Combined legacy, multiple, and single select enumeration
export type EnumSchema =
  SingleSelectEnumSchema | MultiSelectEnumSchema | LegacyEnumSchema;
```

### 5. Extend ElicitResult

The current elicitation result schema only allows returning primitive types. We extend this to include string arrays for MultiSelectEnums:

```typescript theme={null}
export interface ElicitResult extends Result {
  action: "accept" | "decline" | "cancel";
  content?: { [key: string]: string | number | boolean | string[] }; // string[] is new
}
```

## Instance Schema Examples

### Single-Select Without Titles (No change)

```json theme={null}
{
  "type": "string",
  "title": "Color Selection",
  "description": "Choose your favorite color",
  "enum": ["Red", "Green", "Blue"],
  "default": "Green"
}
```

### Legacy Single Select With Titles

```json theme={null}
{
  "type": "string",
  "title": "Color Selection",
  "description": "Choose your favorite color",
  "enum": ["#FF0000", "#00FF00", "#0000FF"],
  "enumNames": ["Red", "Green", "Blue"],
  "default": "#00FF00"
}
```

### Single-Select with Titles

```json theme={null}
{
  "type": "string",
  "title": "Color Selection",
  "description": "Choose your favorite color",
  "oneOf": [
    { "const": "#FF0000", "title": "Red" },
    { "const": "#00FF00", "title": "Green" },
    { "const": "#0000FF", "title": "Blue" }
  ],
  "default": "#00FF00"
}
```

### Multi-Select Without Titles

```json theme={null}
{
  "type": "array",
  "title": "Color Selection",
  "description": "Choose your favorite colors",
  "minItems": 1,
  "maxItems": 3,
  "items": {
    "type": "string",
    "enum": ["Red", "Green", "Blue"]
  },
  "default": ["Green"]
}
```

### Multi-Select with Titles

```json theme={null}
{
  "type": "array",
  "title": "Color Selection",
  "description": "Choose your favorite colors",
  "minItems": 1,
  "maxItems": 3,
  "items": {
    "anyOf": [
      { "const": "#FF0000", "title": "Red" },
      { "const": "#00FF00", "title": "Green" },
      { "const": "#0000FF", "title": "Blue" }
    ]
  },
  "default": ["Green"]
}
```

## Rationale

1. **Standards Compliance**: Aligns with official JSON Schema specification. Standard patterns work with existing JSON Schema validators
2. **Flexibility**: Supports both plain enums and enums with display names for single and multiple choice enums.
3. **Client Implementation:** shows that the additional overhead of implementing a group of checkboxes v/s a single checkbox is minimal: [https://github.com/evalstate/fast-agent/pull/324/files](https://github.com/evalstate/fast-agent/pull/324/files)

## Backwards Compatibility

The `LegacyEnumSchema` type maintains backwards compatible during the migration period. Existing implementations using `enumNames` will continue to work until a protocol-wide deprecation strategy is implemented, and this schema is removed.

## Reference Implementation

**Schema Changes:** [https://github.com/modelcontextprotocol/modelcontextprotocol/pull/1148](https://github.com/modelcontextprotocol/modelcontextprotocol/pull/1148)
Typescript SDK Changes: [https://github.com/modelcontextprotocol/typescript-sdk/pull/1077](https://github.com/modelcontextprotocol/typescript-sdk/pull/1077)
Python SDK Changes: [https://github.com/modelcontextprotocol/python-sdk/pull/1246](https://github.com/modelcontextprotocol/python-sdk/pull/1246)
**Client Implementation:** [https://github.com/evalstate/fast-agent/pull/324/files](https://github.com/evalstate/fast-agent/pull/324/files)
**Working Demo:** [https://asciinema.org/a/anBvJdqEmTjw0JkKYOooQa5Ta](https://asciinema.org/a/anBvJdqEmTjw0JkKYOooQa5Ta)

## Security Considerations

No security implications identified. This change is purely about schema structure and standards compliance.

## Appendix

### Validations

Using stored validations in the JSON Schema Validator at [https://www.jsonschemavalidator.net/](https://www.jsonschemavalidator.net/) we validate:

* All of the example instance schemas from this document against the proposed JSON meta-schema `EnumSchema` in the next section.
* Valid and invalid values against the example instance schemas from this document.

#### Legacy Single Selection

* `EnumSchema` validating a [legacy single select instance schema with titles](https://www.jsonschemavalidator.net/s/lsK7Bn0C)
* The legacy titled single select instance schema validating [a correct single selection](https://www.jsonschemavalidator.net/s/GSk7rnRe)
* The legacy titled single select instance schema validating [an incorrect single selection](https://www.jsonschemavalidator.net/s/3kYvxsVP)

#### Single Selection

* `EnumSchema` validating a [single select instance schema without titles](https://www.jsonschemavalidator.net/s/MBlHW5IQ)
* `EnumSchema` validating a [single select instance schema with titles](https://www.jsonschemavalidator.net/s/s38xt4JV)
* The untitled single select instance schema validating [a correct single selection](https://www.jsonschemavalidator.net/s/M0hkYoeG)
* The untitled single select instance schema invalidating [an incorrect single selection](https://www.jsonschemavalidator.net/s/3Try4BCt)
* The titled single select instance schema validating [a correct single selection](https://www.jsonschemavalidator.net/s/4oDbv9yt)
* The titled single select instance schema invalidating [an incorrect single selection](https://www.jsonschemavalidator.net/s/A2KlNzLH)

#### Multiple Selection

* `EnumSchema` validating the [multi-select instance schema without titles](https://www.jsonschemavalidator.net/s/4uc3Ndsq)
* `EnumSchema` validating the [multi-select instance schema with titles](https://www.jsonschemavalidator.net/s/TmkIqqXI)
* The untitled multi-select instance schema validating [a correct multiple selection](https://www.jsonschemavalidator.net/s/IE8Bkvtg)
  The untitled multi-select instance schema validating invalidating[ an incorrect multiple selection](https://www.jsonschemavalidator.net/s/8tlqjUgW)
  The titled multi-select instance schema validating [a correct multiple selection](https://www.jsonschemavalidator.net/s/Nb1Rw1qa)
  The titled multi-select instance schema validating invalidating [an incorrect multiple selection](https://www.jsonschemavalidator.net/s/MRfyqrVC)

### JSON meta-schema

This is our proposal for the replacement of the current `EnumSchema` in the specification’s `schema.json`.

```json theme={null}
{
  "$schema": "https://json-schema.org/draft-07/schema",
  "definitions": {
    // New Definitions Follow
    "UntitledSingleSelectEnumSchema": {
      "type": "object",
      "properties": {
        "type": { "const": "string" },
        "title": { "type": "string" },
        "description": { "type": "string" },
        "enum": {
          "type": "array",
          "items": { "type": "string" },
          "minItems": 1
        }
      },
      "required": ["type", "enum"],
      "additionalProperties": false
    },

    "UntitledMultiSelectEnumSchema": {
      "type": "object",
      "properties": {
        "type": { "const": "array" },
        "title": { "type": "string" },
        "description": { "type": "string" },
        "minItems": {
          "type": "number",
          "minimum": 0
        },
        "maxItems": {
          "type": "number",
          "minimum": 0
        },
        "items": {
          "type": "object",
          "properties": {
            "type": { "const": "string" },
            "enum": {
              "type": "array",
              "items": { "type": "string" },
              "minItems": 1
            }
          },
          "required": ["type", "enum"],
          "additionalProperties": false
        }
      },
      "required": ["type", "items"],
      "additionalProperties": false
    },

    "TitledSingleSelectEnumSchema": {
      "type": "object",
      "required": ["type", "anyOf"],
      "properties": {
        "type": { "const": "string" },
        "title": { "type": "string" },
        "description": { "type": "string" },
        "anyOf": {
          "type": "array",
          "items": {
            "type": "object",
            "required": ["const", "title"],
            "properties": {
              "const": { "type": "string" },
              "title": { "type": "string" }
            },
            "additionalProperties": false
          }
        }
      },
      "additionalProperties": false
    },

    "TitledMultiSelectEnumSchema": {
      "type": "object",
      "required": ["type", "anyOf"],
      "properties": {
        "type": { "const": "array" },
        "title": { "type": "string" },
        "description": { "type": "string" },
        "anyOf": {
          "type": "array",
          "items": {
            "type": "object",
            "required": ["const", "title"],
            "properties": {
              "const": { "type": "string" },
              "title": { "type": "string" }
            },
            "additionalProperties": false
          }
        }
      },
      "additionalProperties": false
    },

    "LegacyEnumSchema": {
      "properties": {
        "type": {
          "type": "string",
          "const": "string"
        },
        "title": { "type": "string" },
        "description": { "type": "string" },
        "enum": {
          "type": "array",
          "items": { "type": "string" }
        },
        "enumNames": {
          "type": "array",
          "items": { "type": "string" }
        }
      },
      "required": ["enum", "type"],
      "type": "object"
    },

    "EnumSchema": {
      "oneOf": [
        { "$ref": "#/definitions/UntitledSingleSelectEnumSchema" },
        { "$ref": "#/definitions/UntitledMultiSelectEnumSchema" },
        { "$ref": "#/definitions/TitledSingleSelectEnumSchema" },
        { "$ref": "#/definitions/TitledMultiSelectEnumSchema" },
        { "$ref": "#/definitions/LegacyEnumSchema" }
      ]
    }
  }
}
```