# SEP-1577: Sampling With Tools
Source: https://modelcontextprotocol.io/seps/1577--sampling-with-tools

Sampling With Tools

Final

Standards Track

> [!NOTE]
>
> This SEP has reached Final status and is preserved as a historical record of
> the design as accepted. Changes made to the protocol after finalization are
> not reflected here. Refer to the [current
> specification](/specification/latest) and its changelog for authoritative
> requirements.

| Field | Value |
| - | - |
| **SEP** | 1577 |
| **Title** | Sampling With Tools |
| **Status** | Final |
| **Type** | Standards Track |
| **Created** | 2025-09-30 |
| **Author(s)** | Olivier Chafik ([@ochafik](https://github.com/ochafik)) |
| **Sponsor** | None |
| **PR** | [#1577](https://github.com/modelcontextprotocol/modelcontextprotocol/pull/1577) |

***

## Abstract

This SEP introduces `tools` & `toolChoice` params to `sampling/createMessage` and soft-deprecates `includeContext` (fences `thisServer` & `allServers` under a capability). This allows MCP servers to run their own agentic loops using the client's tokens (still under the user supervision), and reduces the complexity of client implementations (context support becoming explicitly optional).

## Motivation

* [Sampling](https://modelcontextprotocol.io/specification/2025-06-18/client/sampling) doesn't support tool calling, although it's a cornerstone of modern agentic behaviour. Without explicit support for it, MCP servers that use Sampling can either try and emulate tool calling w/ complex prompting / custom parsing of the outputs, or are limited to simpler, non-agentic requests. Adding support for tool calling could unlock many novel use cases in the MCP ecosystem.

* Context inclusion is ambiguously defined (see [this doc](https://docs.google.com/document/d/1KUsloHpsjR4fdXdJuofb9jUuK0XWi88clbRm9sWE510/edit?tab=t.0#heading=h.edw7oyac2e87)): it makes it particularly tricky to fully implement sampling, which along with other precautions needed for sampling (unaffected by this SEP) may have contributed to [low adoption of the feature in clients](https://modelcontextprotocol.io/clients#feature-support-matrix) (feature was introduced in the MCP Nov 2024 spec).

Please note some related work:

* [MCP Sampling](https://docs.google.com/document/d/1KUsloHpsjR4fdXdJuofb9jUuK0XWi88clbRm9sWE510/edit?tab=t.0#heading=h.5diekssgi3pq) (@jerome3o-anthropic): extremely similar proposal:
  * Add same tools semantics,
  * Deprecate `includeContext` (doc explains why its semantics are ambiguous)
  * (goes further to suggest explicit context sharing, which is out of scope from this proposal)
* [Allow Prompt/Sampling Messages to contain multiple content blocks. #198](https://github.com/modelcontextprotocol/modelcontextprotocol/pull/198)
  * In this PR we've made `{CreateMessageResult,SamplingMessage}.content` to accept a single content or an array of contents. The `result.content` change is backwards incompatible but is required to support parallel tool calls. The `SamplingMessage.content` change then makes it much more natural to write a tool loop (see example in reference implementation: [toolLoopSampling.ts](https://github.com/modelcontextprotocol/typescript-sdk/blob/d372eff7a764c72619b15a9f31c2756fa402fa14/src/examples/server/toolLoopSampling.ts))

In the "Possible Follow ups" Section below, we give examples of features that were kept out of scope from this SEP but which we took care to make this SEP reasonably compatible with.

## Specification

### Overview

* Add traditional tool call support in [CreateMessageRequest](https://modelcontextprotocol.io/specification/2025-06-18/schema#createmessagerequest) w/ `tools` (w/ JSON schemas) & `toolChoice` params, requiring a server-side tool loop
  * Sampling may now yield ToolCallBlock responses
  * Server needs to call tools by itself
  * Server calls sampling again with ToolResultParamBlock to inject tool results
  * `toolChoice.mode` can be `“auto" | "required" | "none"` to allow common structured outputs use case (see below for possible follow up improvements)
  * Fenced by new capability (`sampling { tools {} }`)
* Fix/update underspecified strings in [CreateMessageResult](https://modelcontextprotocol.io/specification/2025-06-18/schema#createmessageresult):
  * `stopReason: “endTurn" | "stopSequence" | “toolUse" | “maxToken" | string` (explicit enums + open string for compat)
  * `role: “assistant”`
* Soft-deprecate [CreateMessageRequest.params.includeContext](https://modelcontextprotocol.io/specification/2025-06-18/schema#createmessagerequest) != ‘none’ (now fenced by capability)
  * Incentivize context-free sampling implementation

### Protocol changes

* `sampling/createMessage`
  * ~~MUST throw an error when `includeContext is “thisServer” | “allServers”` but `clientCapabilities.sampling.context` is missing~~
  * MUST throw an error when `tool` or `toolChoice` are defined but `clientCapabilities.sampling.tools` is missing
  * Servers SHOULD avoid `[includeContext](https://modelcontextprotocol.io/specification/2025-06-18/schema#createmessagerequest)` != ‘none’`as values`“thisServer”`and`“allServers”\` may be removed in future spec releases.
  * `CreateMessageRequest.messages` MUST balance any “assistant” message w/ a `ToolUseContent` (and `id: $id1`) w/ a “user” message w/ a ToolResultContent (and `tool_result_id: $id1`)
    * Note: this is a requirement for Claude API implementation (parallel tool call must all be responded to in one go)
  * SamplingMessage with tool result content blocks MUST NOT contain other content types.

### Schema changes

* [ClientCapabilities](https://modelcontextprotocol.io/specification/2025-06-18/schema#clientcapabilities)

  ```typescript theme={null}
  interface ClientCapabilities {
    ...
    sampling?: {
      context?: object; // NEW: Allows CreateMessageRequest.params.includeContext != "none"
      tools?: object;   // NEW: Allows CreateMessageRequest.params.{tools,toolChoice}
    };
  }
  ```

* [CreateMessageRequest](https://modelcontextprotocol.io/specification/2025-06-18/schema#createmessagerequest) (use existing [Tool](https://modelcontextprotocol.io/specification/2025-06-18/schema#tool))

  ```typescript theme={null}
  interface CreateMessageRequest {
    method: “sampling/createMessage”;
    params: {
      ...
      messages: SamplingMessage[]; // Note: type updated, see below
      
      tools?: Tool[] // NEW (existing type)

      toolChoice?: ToolChoice // NEW
    };
  }

  interface ToolChoice { // NEW
    mode?: “auto” | "required" | "none";
    // disable_parallel_tool_use?: boolean; // Update (Nov 10): removed, see below
  }
  ```

  * Notes:
    * OpenAI vs. Anthropic API idioms to avoid parallel tool calls:
      * OpenAI: `parallel_tool_calls: false` (top-level param)
      * Anthropic: `tool_choice.disable_parallel_tool_use: true`
        * Preferred here as default value if unset is false (e.g. parallel tool calls allowed)
    * OpenAI vs. Anthropic API re/ `tool_choice` `"none"` vs. `tools`:
      * OpenAI: `tools: [$Foo], tool_choice: "none"` forbids any tool call
        * Preferred behaviour here
      * Anthropic: `tools: [$Foo], tool_choice: {mode: "none"}` may still call tool `Foo`
    * Gemini vs. OAI / Anthropic re/ `disable_parallel_tool_use`:
      * Gemini API has no way to disable parallel tool calls atm (unlike OAI / Anthropic APIs). Removing this flag for now, to be reintroduced when Gemini has any way of supporting it. Otherwise clients would get unexpected multiple tool calls (or alternatively if implemented that way, unexpected failures / costly retry until a single tool call is emitted)
      * Gemini API's [Function calling modes](https://ai.google.dev/gemini-api/docs/function-calling?example=meeting#function_calling_modes) have an `ANY` value that should match the proposed `required`

* [SamplingMessage](https://modelcontextprotocol.io/specification/2025-06-18/schema#samplingmessage):

  ```typescript theme={null}
  /*
    BEFORE:
    
    interface SamplingMessage {
      content: TextContent | ImageContent | AudioContent
      role: Role;
    }
  */

  type SamplingMessage = UserMessage | AssistantMessage; // NEW

  type AssistantMessageContent =
    TextContent | ImageContent | AudioContent | ToolUseContent;
  type UserMessageContent =
    TextContent | ImageContent | AudioContent | ToolResultContent;
  interface AssistantMessage {
    // NEW
    role: "assistant";
    content: AssistantMessageContent | AssistantMessageContent[];
  }

  interface ToolUseContent {
    // NEW
    type: "tool_use";
    name: string;
    id: string;
    input: object;
  }

  interface UserMessage {
    // NEW
    role: "user";
    content: UserMessageContent | UserMessageContent[];
  }

  interface ToolResultContent {
    // NEW
    _meta?: { [key: string]: unknown };
    type: "tool_result";
    toolUseId: string;
    content: ContentBlock[];
    structuredContent: object;
    isError?: boolean;
  }
  ```

* Notes:
  * Differences of role vs. content type when it comes to tool calling between APIs:
    * OpenAI: `role: “system" | “user" | “assistant" | “tool"` (where tool is for tool results), while tool calls are nested in assistant messages, content is then typically null but some “OpenAI compatible” APIs accept non-null values
      * ```typescript theme={null}
        [
          { role: "user", content: "what is the temperature in london?" },
          {
            role: "assistant",
            content: "Let me use a tool...",
            tool_calls: [
              {
                id: "call_1",
                type: "function",
                function: {
                  name: "get_weather",
                  arguments: '{"location": "London"}',
                },
              },
            ],
          },
          {
            role: "tool",
            content: '{"temperature": 20, "condition": "sunny"}',
            tool_call_id: "call_1",
          },
        ];
        ```
    * Claude API: `role: “user" | “assistant"`, tool use and result are passed through specially-typed message content parts:
      * ```typescript theme={null}
        [
          {
            "role": "user",
            "content": [
              {
                "type": "text",
                "text": "what is the temperature in london?"
              }
            },
          {
            "role": "assistant",
            "content": [
              {
                "type": "text",
                "text": "Let me use a tool..."
              },
              {
                "type": "tool_use",
                "id": "call_1",
                "name": "get_weather",
                "input": {"location": "London"}
              }
            ]
          },
          {
            "role": "user",
            "content": [
              {
                "type": "tool_result",
                "tool_call_id": "call_1",
                "content": {"temperature": 20, "condition": "sunny"}
              }
            ]
          }
        ]
        ```
    * Gemini API:
      * `function` role (similar to OAI's `tool` role)
      * No tool call id concept ([function calling](https://ai.google.dev/gemini-api/docs/function-calling?example=meeting#parallel_function_calling): Gemini requires tool results to be provided in the exact same order as the tool use parts. An implementation could generate the tool call ids and use them to reorder the tool results if needed.

* [CreateMessageResult](https://modelcontextprotocol.io/specification/2025-06-18/schema#createmessageresult)

  ```typescript theme={null}
  /*
    BEFORE:

    interface CreateMessageResult {
      _meta?: { [key: string]: unknown };
      content: TextContent | ImageContent | AudioContent;
      role: Role;
      stopReason?: string;
      [key: string]: unknown;
  }
  */
  interface CreateMessageResult {
    _meta?: { [key: string]: unknown };

    content: AssistantMessageContent | AssistantMessageContent[] // UPDATED

    role: "assistant"; // UPDATED

    stopReason?: “endTurn" | "stopSequence" | “toolUse" | “maxToken" | string // UPDATED

    [key: string]: unknown;
  }
  ```

  * Notes:
    * Backwards compatibility issue: returning CreateMessageResult.content as an array of contents OR a single content is problematic, so we propose:
      * `sampling/createMessage` MUST NOT return an array in `CreateMessageResult.content` before spec version Nov 2025.
        * This guarantees wire-level backwards-compatibility
      * Existing code that uses sampling may break w/ new SDK releases as it will need to test content to know if it's an array or a single block, and act accordingly.
      * This seems reasonable(?)
    * `CreateMessageResult.stopReason` field is currently defined as an open `string`, and the spec only mentions the `endTurn` as example value.
    * OpenAI vs. Anthropic API idioms
      * Finish/stop reason
        * OpenAI’s [ChatCompletion](https://platform.openai.com/docs/api-reference/chat/object): `finish_reason: “stop” | “length” | “tool_use”` (…?)
        * [Anthropic](https://docs.claude.com/en/api/handling-stop-reasons): `stop_reason: “end_turn” | “max_tokens” | “stop_sequence” | “tool_use” | “pause_turn” | “refusal”`

## Possible Follow ups

These are out of scope for this SEP, but care was taken not to preclude them, so where appropriate we give examples of how they could be implemented on top of / after this SEP.

### Streaming support

See: [Streaming tool use results #117](https://github.com/modelcontextprotocol/modelcontextprotocol/issues/117)

This could be important for some longer-running use cases or when latency is important, but would play better w/ streaming support in MCP tools.

A possible way to implement this would be to use notifications w/ payload, and possibly create a new method `sampling/createMessageStreamed`. Both should be orthogonal w/ this SEP (but we'd need to create delta types for results, similar to streaming APIs in inference API such as Claude API and OpenAI API).

### Cache friendliness updates

Two bits needed here:

* Introduce cache awareness
  * Implicit caching guidelines phrased as SHOULDs
  * Explicit cache points and TTL semantics [as in the Claude API](https://docs.claude.com/en/docs/build-with-claude/prompt-caching)? (incl. beta behaviour for longer caching)
    * Pros: easy to implement *for at least 1 implementor (Anthropic)*
    * Cons: if hard to implement for others, unlikely to get approval.
  * “Whole prompt” / prompt-prefix cache w/ an explicit key [as in the OpenAI API](https://platform.openai.com/docs/api-reference/responses/create#responses-create-prompt_cache_key)?
    * Pros:
      * simpler for users (no need to think about where the shared prefix stops)
      * implicitly supports updating the cache (maybe even as subtree)
    * Cons: possibly harder to implement / more storage inefficient
* Introduce allowed_tools feature to enable / disable tools w/o breaking context caching
  * Relevant to this SEP as we may want to merge this feature [under the tool_choice field, similar to what OpenAI did](https://platform.openai.com/docs/guides/function-calling).

    ```typescript theme={null}
    interface ToolChoice { // NEW
      mode?: “auto” | "required";
      allowed_tools?: string[]
    }
    ```

### Allow client to call the server’s tools by itself in an agentic loop

From the server’s perspective, that would remove the need to call tools by itself / inject tool results in follow up sampling calls.

The MCP server would just allowlist its own tools in the sampling request, w/t a dedicated tool definition such as:

```typescript theme={null}
{
  type: "server-tool"; // MCP tool from same server.
  name: string;
}
```

Pros:

* Safe, limited to that server’s tools.
* If we propagate the mcp-session-id, can leverage keep any server-side session context / caching

### Allow client to call any other MCP servers’ tools by itself in an agentic loop

Although this sounds similar to the previous one (allow only same server’s tools), this option wouldn’t need a protocol change / could be entirely done by the client as an implementation detail of their sampling support.

The end user would allowlist tools from any other MCP server for use in a sampling request, without the server having to ask for anything. The client UI would e.g. display a tool selection UI as part of the sampling approval flow, auto enabling tools from same server by default.

Pros:

* Technically no spec change needed (if anything, mention this as a freedom clients have)
* Possibly similar to what [CreateMessageRequest.params.includeContext](https://modelcontextprotocol.io/specification/2025-06-18/schema#createmessagerequest) = thisServer / allServers intended semantics may have meant
  * `CreateMessageRequest.params.allowImplicitToolCalls = “none” | “thisServer” | “allServers”`
    (assuming we wanted to give the server any control over this)

Cons:

* Classifier might be needed to avoid High potential for privacy leaks / abuse
  * If user approves Gmail MCP tool usage / delegation by mistake, server gets access to their private emails through sampling

### Allow server to list & call clients’ tools (client/server → p2p)

If we say the client can now expose tools that the server can call, it opens a set of possibilities:

* The client can “forward” other servers’ tools (maybe w/ some namespacing for seamless aggregation)
  * The server can then call these tools as part of its tool loop.
* Client & Server semantics start to lose weight, we enter a more peer-to-peer, symmetrical relationship
  * Client could also ask a server for sampling, while we’re at it
  * Symmetry at the protocol layer, but still directionality at the transport layer (e.g. for HTTP transport, direction of POST requests still matters)

### Simplify structured outputs use case

A major use case of sampling is to get outputs that conform to a given schema.

This is possible in [OpenAI’s API](https://platform.openai.com/docs/guides/structured-outputs) for instance.

The most common workaround is to give a single tool and set `tool_choice: "required"`, which guarantees the output is a ToolCall containing inputs that conform to the tool’s input schema.

While this SEP proposes we enable this `"required"`-based workaround, as a follow up it would be great to provide more explicit / simpler JSON schema support, which would also allow schema types not allowed in tool inputs (which require an object w/ properties, so one has to pick at least a name for their outputs, which requires thinking / interplay w/ the prompting strategy):

```typescript theme={null}
interface CreateMessageRequest {
  method: “sampling/createMessage”;
  params: {
    messages: SamplingMessage[];
    ...
    format: {
      type: "json_schema",
      "schema": {
        "type": "array",
        "minItems": 5,
        "maxItems": 100
      }
    }
  }
```