# SEP-1613: Establish JSON Schema 2020-12 as Default Dialect for MCP
Source: https://modelcontextprotocol.io/seps/1613-establish-json-schema-2020-12-as-default-dialect-f

Establish JSON Schema 2020-12 as Default Dialect for MCP

Final

Standards Track

> [!NOTE]
>
> This SEP has reached Final status and is preserved as a historical record of
> the design as accepted. Changes made to the protocol after finalization are
> not reflected here. Refer to the [current
> specification](/specification/latest) and its changelog for authoritative
> requirements.

| Field | Value |
| - | - |
| **SEP** | 1613 |
| **Title** | Establish JSON Schema 2020-12 as Default Dialect for MCP |
| **Status** | Final |
| **Type** | Standards Track |
| **Created** | 2025-10-06 |
| **Author(s)** | Ola Hungerford |
| **Sponsor** | None |
| **PR** | [#1613](https://github.com/modelcontextprotocol/modelcontextprotocol/pull/1613) |

***

## Abstract

This SEP establishes JSON Schema 2020-12 as the default dialect for embedded schemas within MCP messages (tool `inputSchema`/`outputSchema` and elicitation `requestedSchema` fields). Schemas may explicitly declare alternative dialects via the `$schema` field. This resolves ambiguity that has caused compatibility issues between implementations.

## Motivation

The MCP specification does not explicitly state which JSON Schema version to use for embedded schemas. This has caused:

* Validation failures between clients and servers assuming different versions
* Implementation divergence across SDK ecosystems
* Developer uncertainty requiring arbitrary version choices

Community discussion (GitHub Discussion #366, PR #655) revealed that implementations were split between draft-07 and 2020-12, with multiple maintainers and community members expressing strong preference for 2020-12 as the default.

## Specification

### 1. Default Dialect

Embedded JSON schemas within MCP messages **MUST** conform to [JSON Schema 2020-12](https://json-schema.org/draft/2020-12/schema) when no `$schema` field is present.

### 2. Explicit Dialect Declaration

Schemas **MAY** include an explicit `$schema` field to declare a different dialect:

```json theme={null}
{
  "$schema": "https://json-schema.org/draft/2020-12/schema",
  "type": "object",
  "properties": {
    "name": { "type": "string" }
  }
}
```

### 3. Schema Validation Requirements

* Schemas **MUST** be valid according to their declared or default dialect
* The `inputSchema` field **MUST NOT** be `null`

**For tools with no parameters**, use one of these valid approaches:

* `true` - accepts any input (most permissive)
* `{}` - equivalent to `true`, accepts any input
* `{ "type": "object" }` - accepts any object with any properties
* `{ "type": "object", "additionalProperties": false }` - accepts only empty objects `{}`

**Example** for a tool with no parameters:

```json theme={null}
{
  "name": "get_current_time",
  "description": "Returns the current server time",
  "inputSchema": {
    "type": "object",
    "additionalProperties": false
  }
}
```

### 4. Scope of Application

This specification applies to:

* `tools/list` response: `inputSchema` and `outputSchema`
* `prompts/elicit` request: `requestedSchema`
* Future MCP features embedding JSON Schema definitions

### 5. Implementation Requirements

**Servers MUST:**

* Generate schemas conforming to 2020-12 by default
* Include explicit `$schema` when using non-default dialects

**Clients MUST:**

* Validate schemas according to declared or default dialect
* Support at least JSON Schema 2020-12

## Rationale

### Why 2020-12?

1. **Ecosystem alignment**: Python SDK (via Pydantic) and Go SDK implementations prefer/use 2020-12
2. **Modern features**: Better validation capabilities and composition support
3. **Community preference**: Multiple maintainers and community members in PR #655 discussion advocated for 2020-12 over draft-07
4. **Current standard**: 2020-12 is the stable version as of 2025

### Why allow explicit declaration?

* Supports migration paths for existing schemas
* Provides flexibility without protocol changes
* Follows JSON Schema best practices

### Alternatives considered

* **Draft-07 as default**: Rejected after community feedback; older version with less capability
* **No default**: Rejected as unnecessarily verbose; adds boilerplate
* **Multiple equal versions**: Rejected; creates unpredictability and fragmentation

## Backward Compatibility

This is technically a **clarification**, and not a breaking change:

* Existing schemas without `$schema` default to 2020-12
* Servers can add explicit `$schema` during transition
* Basic schemas (type, properties, required) work across versions

**Migration may be needed for schemas assuming draft-07 by default:**

* Schemas using `dependencies` (→ `dependentSchemas` + `dependentRequired`)
* Positional array validation (→ `prefixItems`)

**Migration strategy:** Add explicit `$schema: "http://json-schema.org/draft-07/schema#"` during transition, then update to 2020-12 features.

## Reference Implementation

### SDK Implementations

**Python SDK** - Already compatible:

* Uses Pydantic for schema generation
* Pydantic defaults to 2020-12 via `.model_json_schema()`

**Go SDK** - Implemented 2020-12:

* Explicit 2020-12 implementation completed
* Confirmed by @samthanawalla in PR #655 discussion

**Other SDKs:**

* May require updates but based on other examples, there should be straightforward or out-of-the-box options to support this. I can add more examples here or we can create issues to follow up on these after acceptance.

## Security Implications

No specific security implications have been identified from establishing 2020-12 as the default dialect. The clarification reduces ambiguity that could lead to validation mismatches between implementations, which is a minor security improvement through increased predictability.

Implementations should use well-maintained JSON Schema validator libraries and keep them updated, as with any dependency.

## Related Work

### [SEP-1330: Elicitation Enum Schema Improvements](https://github.com/modelcontextprotocol/modelcontextprotocol/issues/1330)

**SEP-1330** proposes deprecating the non-standard `enumNames` property in favor of JSON Schema 2020-12 compliant patterns. This work is directly enabled by establishing 2020-12 as the default dialect.

**Implementation Consideration:**\
As noted in SEP-1330 discussion, there is some concern about parsing complexity with advanced JSON Schema features like `oneOf` and `anyOf`. However, these features are part of the JSON Schema standard and well-supported by mature validator libraries. Implementations can balance standards compliance with their parsing needs by using well-tested JSON Schema validation libraries.

### [SEP-834: Full JSON Schema 2020-12 Support](https://github.com/modelcontextprotocol/modelcontextprotocol/issues/834)

This SEP establishes the foundation (default dialect) while SEP-834 addresses comprehensive support for 2020-12 features.

## Open Questions

The schema for the spec itself references `draft-07` and the `typescript-json-schema` package we use to generate it only supports draft-07.

Options:

1. Update schema generation script to patch to 2020-12 after generation (this is what I did in the current PR)
2. Switch to a different schema generator that supports 2020-12
3. Leave as-is since it doesn't actually conflict with the spec?

Personally I'd prefer (1) in the short term and then (2) as a follow-up.