# SEP-1686: Tasks
Source: https://modelcontextprotocol.io/seps/1686-tasks

Tasks

Final

Standards Track

> [!NOTE]
>
> This SEP has reached Final status and is preserved as a historical record of
> the design as accepted. Changes made to the protocol after finalization are
> not reflected here. Refer to the [current
> specification](/specification/latest) and its changelog for authoritative
> requirements.

| Field | Value |
| - | - |
| **SEP** | 1686 |
| **Title** | Tasks |
| **Status** | Final |
| **Type** | Standards Track |
| **Created** | 2025-10-20 |
| **Author(s)** | Surbhi Bansal, Luca Chang |
| **Sponsor** | None |
| **PR** | [#1686](https://github.com/modelcontextprotocol/modelcontextprotocol/pull/1686) |

***

## Abstract

> This SEP is preserved as a historical record of the experimental tasks feature shipped in the `2025-11-25` specification. The code examples below are non-normative pseudocode written against the v1 SDKs. The draft specification moves tasks out of the core protocol and into the `io.modelcontextprotocol/tasks` extension ([SEP-2663](./2663-tasks-extension.md)).

This SEP improves support for task-based workflows in the Model Context Protocol (MCP). It introduces both the **task primitive** and the associated **task ID**, which can be used to query the state and results of a task, up to a server-defined duration after the task has completed. This primitive is designed to augment other requests (such as tool calls) to enable call-now, fetch-later execution patterns across all requests for servers that support this primitive.

## Motivation

The current MCP specification supports tool calls that execute a request and eventually receive a response, and tool calls can be passed a progress token to integrate with MCP’s progress-tracking functionality, enabling host applications to receive status updates for a tool call via notifications. However, there is no way for a client to explicitly request the status of a tool call, resulting in states where it is possible for a tool call to have been dropped on the server, and it is unknown if a response or a notification may ever arrive. Similarly, there is no way for a client to explicitly retrieve the result of a tool call after it has completed — if the result was dropped, clients must call the tool again, which is undesirable for tools expected to take minutes or more. This is particularly relevant for MCP servers abstracting existing workflow-based APIs, such as AWS Step Functions, Workflows for Google Cloud, or APIs representing CI/CD pipelines, among other applications.

Today, it is possible for individual MCP servers to represent tools in a way that enables this, with certain compromises. For example, a server may expose a `long_running_tool` and wish to support this pattern, splitting it into three separate tools to accommodate this:

1. `start_long_running_tool`: This would start the work represented by `long_running_tool` and return a tracking token of some kind, such as a job ID.
2. `get_long_running_tool_status(token)`: This would accept the tracking token and return the current status of the tool call, informing the caller that the operation is still ongoing.
3. `get_long_running_tool_result(token)`: This would accept the tracking token and return the result of the tool call, if it is available.

Representing a tool in this way seems to solve for the use case, but it introduces a new problem: Tools are generally-expected to be orchestrated by an agent, and agent-driven polling is both unnecessarily expensive and inconsistent — it relies on prompt engineering to steer an agent to poll at all. In the original `long_running_tool` case, the client had no way of knowing if a response would ever be received, while in the `start_long_running_tool` case, the application has no way of knowing if the agent will orchestrate tools according to the specific contract of the server.

It is also impossible for the host application to take ownership of this orchestration, as this tool-splitting is both conventions-based and may be implemented in different ways across MCP servers — one server may have three tools for one conceptual operation (as in our example), or it may have more, in the case of more complex, multi-step operations.

On the other hand, if active task polling is not needed, existing MCP servers can fully-wrap a workflow API in a single tool call that polls for a result, but this introduces an undesirable implementation cost: an MCP server wrapping an existing workflow API is a server that only exists for polling other systems.

**Affected Customer Use Cases**
These concerns are backed by real use cases that Amazon has seen both internally and with their external customers (identities redacted where non-public):

**1. Healthcare & Life Sciences Data Analysis**
***Challenge:*** Amazon’s customers in the healthcare and life sciences industry are attempting to use MCP to wrap existing computational tools to analyze molecular properties and predict drug interactions, processing hundreds of thousands of data points per job from chemical libraries through multiple inference models simultaneously. These complex, multi-step workflows require a way to actively check statuses, as they take upwards of several hours, making retries undesirable.
***Current Workaround:*** Not yet determined.
***Impact:*** Cannot integrate with real-time research workflows, prevents interactive drug discovery platforms, and blocks automated research pipelines. These customers are looking for best practices for workflow-based tool calls and have noted the lack of first-class support in MCP as a concern. If these customers do not have a solution for long-running tool calls, they will likely forego MCP and continue using their existing platforms.
***Ideal:*** Concurrent and poll-able tool calls as an answer for operations executing in the range of a few minutes, and some form of push notification system to avoid blocking their agents on long analyses on the order of hours. This SEP supports the former use case, and offers a framework that could extend to support the latter.

**2. Enterprise Automation Platforms**
***Challenge:*** Amazon’s large enterprise customers are looking to develop internal MCP platforms to automate SDLC processes across their organizations, extending to sales, customer service, legal, HR, and cross-divisional teams. They have noted they have long-running agent and agent-tool interactions, supporting complex business process automation.
***Current Workaround:*** Not yet determined. Considering an application-level system outside of MCP backed by webhooks.
***Impact:*** Limitations related to the host application being unaware of tool execution state prevent complex business process automation and limit sophisticated multi-step operations. These customers want to dispatch processes concurrently and collect their results later, and are noting the lack of explicit late-retrieval as a concern — and are considering involved application-level notification systems as a possible workaround.
***Ideal:*** Built-in mechanisms for actively checking the status of ongoing work to avoid needing to implement notification systems specific to their own tool conventions themselves.

**3. Code Migration Workflows**
**_Challenge_:** Amazon has automated code migration and transformation tools to perform upgrades across its own codebases and those of external customers, and is attempting to wrap those tools in MCP servers. These migrations analyze dependencies, transform code to avoid deprecated runtime features, and validate changes across multiple repositories. These migrations range from minutes to hours depending on migration scope, complexity, and validation requirements.
***Current Workaround:*** Developers implement manual tracking by splitting a job into `create` and `get` tools, forcing models to manage state and repeatedly poll for completion.
***Impact:*** Poor developer experience due to needing to replicate this hand-rolled polling mechanism across many tools. One team had to debug an issue where the model would hallucinate job names if it hadn’t listed them first. Validating that this does not happen across many tools in a large toolset is time-consuming and error-prone.
***Ideal:*** Support natively polling tool state at the data layer to support pushing a tool to the background and avoiding blocking other tasks in the chat session, while still supporting deterministic polling and result retrieval. The team needs the same pattern across many tools in their MCP servers, and wants a common solution across them, which this SEP directly supports.

**4. Test Execution Platforms**
***Challenge:*** Amazon’s internal test infrastructure executes comprehensive test suites including thousands of cases, integration tests across services, and performance benchmarks. They have built an MCP server wrapping this existing infrastructure.
***Current Workaround:*** For streaming test logs, the MCP server exposes a tool that can read a range of log lines, as it cannot effectively notify the client when the execution is complete. There is not yet any workaround for executing test runs.
***Impact:*** Cannot run a test suite and stream its logs simultaneously without a single hours-long tool call, which would time out on either the client or the server. This prevents agents from looking into test failures in an incomplete test run until the entire test suite has completed, potentially hours later.
***Ideal:*** Support host application-driven tool polling for intermediate results, so a client can be notified when a long-running tool is complete. This SEP does not fully-support this use case (it does enable polling), but the Task execution model can be extended to do so, as discussed in the “Future Work” section.

**5. Deep Research**
***Challenge:*** Deep research tools spawn multiple research agents to gather and summarize information about topics, going through several rounds of search and conversation turns internally to produce a final result for the caller application. The tool takes an extended amount of time to execute, and it is not always clear if the tool is still executing.
***Current Workaround:*** The research tool is split into a separate `create` tool to create a report job and a `get` tool to get the status/result of that job later.
***Impact:*** When using this with host applications, the agent sometimes runs into issues calling the `get` tool repeatedly — in particular, it calls the tool once before ending its conversation turn, claiming to be "waiting" before calling the tool again. It cannot resume until receiving a new user message. This also complicates expiration times, as it is not possible to predict when the client will retrieve the result when this occurs. It is possible to work around this by adding a `wait` tool for the model, but this prevents the model from doing anything else concurrently.
***Ideal:*** Support polling a tool call’s state in a deterministic way and notify the model when a result is ready, so the tool result can be immediately retrieved and deleted from the server. Other than notifying the model (a host application concern), this SEP fully supports this use case.

**6. Agent-to-Agent Communication (Multi-Agent Systems)**
***Challenge:*** One of Amazon’s internal multi-agent systems for customer question answering faces scenarios where agents require significant processing time for complex reasoning, research, or analysis. When agents communicate through MCP, slow agents cause cascading delays throughout this system, as agents are forced to wait on their peers to complete their work.
***Current Workaround:*** Not yet determined.
***Impact:*** Communication pattern creates cascading delays, prevents parallel agent processing, and degrades system responsiveness for other time-sensitive interactions.
***Ideal:*** Some method to allow agents to perform other work concurrently and get notified once long-running tasks complete. This SEP supports this use case by enabling host applications to implement background polling for select tool calls without blocking agents.

These use cases demonstrate that a mechanism to actively track tool calls and defer results is a real requirement for these types of MCP deployments in production environments.

**Integration with Existing Architectures**
Many workflow-driven systems already provide active execution-tracking capabilities with built-in status metadata, monitoring, and data retention policies. This proposal enables MCP servers to expose these existing APIs with thin MCP wrappers while maintaining their existing reliability.

**Benefits for Existing Architectures:**

* **Leverage Existing State Management:** Systems like AWS Step Functions, Workflows for Google Cloud, and CI/CD platforms already maintain execution state, logs, and results. MCP servers can expose these systems' existing APIs without pushing the responsibility of polling to a fallible agent.
* **Preserve Native Monitoring:** Existing monitoring, alerting, and observability tools continue to work unchanged. The execution happens almost entirely within the existing workflow-management system.
* **Reduce Implementation Overhead:** Server implementers don't need to build new state management, persistence, or monitoring infrastructure. They can focus on the MCP protocol mapping of their existing APIs to tasks.

This SEP simplifies integration with existing workflows and allows workflow services to continue to manage their own state while delivering a quality customer experience, rather than offloading to agent-polling or building MCP servers that do nothing but poll other services.

## Specification

This SEP introduces a mechanism for requestors (which can be either clients or servers, depending on the direction of communication) to augment their requests with **tasks**. Tasks are durable state machines that carry information about the underlying execution state of the request they wrap, and are intended for requestor polling and deferred result retrieval. Each task is uniquely identifiable by a requestor-generated **task ID**.

### 1. User Interaction Model

Tasks are designed to be **application-driven**—receivers tightly-control which requests (if any) support task-based execution and manage the lifecycles of those tasks; meanwhile, requestors own the responsibility for augmenting requests with tasks, and for polling on the results of those tasks.

Implementations are free to expose tasks through any interface pattern that suits their needs—the protocol itself does not mandate any specific user interaction model.

### 2. Capabilities

Servers and clients that support task-augmented requests **MUST** declare a `tasks` capability during initialization. The `tasks` capability is structured by request category, with boolean properties indicating which specific request types support task augmentation.

Refer to [https://github.com/modelcontextprotocol/modelcontextprotocol/pull/1732](https://github.com/modelcontextprotocol/modelcontextprotocol/pull/1732) for details.

### 3. Protocol Messages

#### 3.1. Creating Tasks

To create a task, requestors send a request with the `modelcontextprotocol.io/task` key included in `_meta`, with a `taskId` value representing the task ID. Requestors **MAY** include a `keepAlive`, with a value representing how long after completion the requestor would like the task results to be kept for.

**Request:**

```json theme={null}
{
  "jsonrpc": "2.0",
  "id": 1,
  "method": "some_method",
  "params": {
    "_meta": {
      "modelcontextprotocol.io/task": {
        "taskId": "786512e2-9e0d-44bd-8f29-789f320fe840",
        "keepAlive": 60000
      }
    }
  }
}
```

#### 3.2. Getting Tasks

To retrieve the state of a task, requestors send a `tasks/get` request:

**Request:**

```json theme={null}
{
  "jsonrpc": "2.0",
  "id": 3,
  "method": "tasks/get",
  "params": {
    "taskId": "786512e2-9e0d-44bd-8f29-789f320fe840",
    "_meta": {
      "modelcontextprotocol.io/related-task": {
        "taskId": "786512e2-9e0d-44bd-8f29-789f320fe840"
      }
    }
  }
}
```

**Response:**

```json theme={null}
{
  "jsonrpc": "2.0",
  "id": 3,
  "result": {
    "taskId": "786512e2-9e0d-44bd-8f29-789f320fe840",
    "keepAlive": 30000,
    "pollFrequency": 5000,
    "status": "submitted",
    "_meta": {
      "modelcontextprotocol.io/related-task": {
        "taskId": "786512e2-9e0d-44bd-8f29-789f320fe840"
      }
    }
  }
}
```

#### 3.3. Retrieving Task Results

To retrieve the result of a completed task, requestors send a `tasks/result` request:

**Request:**

```json theme={null}
{
  "jsonrpc": "2.0",
  "id": 4,
  "method": "tasks/result",
  "params": {
    "taskId": "786512e2-9e0d-44bd-8f29-789f320fe840",
    "_meta": {
      "modelcontextprotocol.io/related-task": {
        "taskId": "786512e2-9e0d-44bd-8f29-789f320fe840"
      }
    }
  }
}
```

**Response:**

```json theme={null}
{
  "jsonrpc": "2.0",
  "id": 4,
  "result": {
    "content": [
      {
        "type": "text",
        "text": "Current weather in New York:\nTemperature: 72°F\nConditions: Partly cloudy"
      }
    ],
    "isError": false,
    "_meta": {
      "modelcontextprotocol.io/related-task": {
        "taskId": "786512e2-9e0d-44bd-8f29-789f320fe840"
      }
    }
  }
}
```

#### 3.4. Task Creation Notification

When a receiver creates a task, it **MUST** send a `notifications/tasks/created` notification to inform the requestor that the task has been created and polling can begin.

**Notification:**

```json theme={null}
{
  "jsonrpc": "2.0",
  "method": "notifications/tasks/created",
  "params": {
    "_meta": {
      "modelcontextprotocol.io/related-task": {
        "taskId": "786512e2-9e0d-44bd-8f29-789f320fe840"
      }
    }
  }
}
```

The task ID is conveyed through the `modelcontextprotocol.io/related-task` metadata key. The notification parameters are otherwise empty.

This notification resolves the race condition where a requestor might attempt to poll for a task before the receiver has finished creating it. By sending this notification immediately after task creation, the receiver signals that the task is ready to be queried via `tasks/get`.

Receivers that do not support tasks (and thus ignore task metadata in requests) will not send this notification, allowing requestors to fall back to waiting for the original request response.

#### 3.5. Listing Tasks

To retrieve a list of tasks, requestors send a `tasks/list` request. This operation supports pagination.

**Request:**

```json theme={null}
{
  "jsonrpc": "2.0",
  "id": 5,
  "method": "tasks/list",
  "params": {
    "cursor": "optional-cursor-value"
  }
}
```

**Response:**

```json theme={null}
{
  "jsonrpc": "2.0",
  "id": 5,
  "result": {
    "tasks": [
      {
        "taskId": "786512e2-9e0d-44bd-8f29-789f320fe840",
        "status": "working",
        "keepAlive": 30000,
        "pollFrequency": 5000
      },
      {
        "taskId": "abc123-def456-ghi789",
        "status": "completed",
        "keepAlive": 60000
      }
    ],
    "nextCursor": "next-page-cursor"
  }
}
```

#### 3.6 Deleting Tasks

To explicitly delete a task and its associated results, requestors send a `tasks/delete` request.

**Request:**

```json theme={null}
{
  "jsonrpc": "2.0",
  "id": 6,
  "method": "tasks/delete",
  "params": {
    "taskId": "786512e2-9e0d-44bd-8f29-789f320fe840",
    "_meta": {
      "modelcontextprotocol.io/related-task": {
        "taskId": "786512e2-9e0d-44bd-8f29-789f320fe840"
      }
    }
  }
}
```

**Response:**

```json theme={null}
{
  "jsonrpc": "2.0",
  "id": 6,
  "result": {
    "_meta": {
      "modelcontextprotocol.io/related-task": {
        "taskId": "786512e2-9e0d-44bd-8f29-789f320fe840"
      }
    }
  }
}
```

### 4. Behavior Requirements

These requirements apply to all parties that support receiving task-augmented requests.

#### 4.1. Task Support and Handling

1. Receivers that do not support task augmentation on a request **MUST** process the request normally, ignoring any task metadata in `_meta`.
2. Receivers that support task augmentation **MAY** choose which request types support tasks.

#### 4.2. Task ID Requirements

1. Task IDs **MUST** be a string value.
2. Task IDs **SHOULD** be unique across all tasks controlled by the receiver.
3. The receiver of a request with a task ID in its `_meta` **MAY** validate that the provided task ID has not already been associated with a task controlled by that receiver.

#### 4.3. Task Status Lifecycle

1. Tasks **MUST** begin in the `submitted` status when created.
2. Receivers **MUST** only transition tasks through the following valid paths:
   1. From `submitted`: may move to `working`, `input_required`, `completed`, `failed`, `cancelled`, or `unknown`
   2. From `working`: may move to `input_required`, `completed`, `failed`, `cancelled`, or `unknown`
   3. From `input_required`: may move to `working`, `completed`, `failed`, `cancelled`, or `unknown`
   4. Tasks in `completed`, `failed`, `cancelled`, or `unknown` status **MUST NOT** transition to any other status (terminal states)
3. Receivers **MAY** move directly from `submitted` to `completed` if execution completes immediately.
4. The `unknown` status is a terminal fallback state for unexpected error conditions. Receivers **SHOULD** use `failed` with an error message instead when possible.

**Task Status State Diagram:**

```mermaid theme={null}
stateDiagram-v2
    [*] --> submitted

    submitted --> working
    submitted --> terminal

    working --> input_required
    working --> terminal

    input_required --> working
    input_required --> terminal

    terminal --> [*]

    note right of terminal
        Terminal states:
        • completed
        • failed
        • cancelled
        • unknown
    end note
```

#### 4.4. Input Required Status

1. When a receiver sends a request associated with a task (e.g., elicitation, sampling), the receiver **MUST** move the task to the `input_required` status.
2. The receiver **MUST** include the `modelcontextprotocol.io/related-task` metadata in the request to associate it with the task.
3. When the receiver receives all required responses, the task **MAY** transition out of `input_required` status (typically back to `working`).
4. If multiple related requests are pending, the task **SHOULD** remain in `input_required` status until all are resolved.

#### 4.5. Keep-Alive and Resource Management

1. Receivers **MAY** override the requested `keepAlive` duration.
2. Receivers **MUST** include the actual `keepAlive` duration (or `null` for unlimited) in `tasks/get` responses.
3. After a task reaches a terminal status (`completed`, `failed`, or `cancelled`) and its `keepAlive` duration has elapsed, receivers **MAY** delete the task and its results.
4. Receivers **MAY** include a `pollFrequency` value (in milliseconds) in `tasks/get` responses to suggest polling intervals. Requestors **SHOULD** respect this value when provided.

#### 4.6. Result Retrieval

1. Receivers **MUST** only return results from `tasks/result` when the task status is `completed`.
2. Receivers **MUST** return an error if `tasks/result` is called for a task in any other status.
3. Requestors **MAY** call `tasks/result` multiple times for the same task while it remains available.

#### 4.7. Associating Task-Related Messages

1. All requests, notifications, and responses related to a task **MUST** include the `modelcontextprotocol.io/related-task` key in their `_meta`, with the value set to an object with a `taskId` matching the associated task ID.
2. For example, an elicitation that a task-augmented tool call depends on **MUST** share the same related task ID with that tool call's task.

#### 4.8. Task Cancellation

1. When a receiver receives a `notifications/cancelled` notification for the JSON-RPC request ID of a task-augmented request, the receiver **SHOULD** immediately move the task to the `cancelled` status and cease all processing associated with that task.
2. Due to the asynchronous nature of notifications, receivers **MAY** not cancel task processing instantaneously. Receivers **SHOULD** make a best-effort attempt to halt execution as quickly as possible.
3. If a `notifications/cancelled` notification arrives after a task has already reached a terminal status (`completed`, `failed`, `cancelled`, or `unknown`), receivers **SHOULD** ignore the notification.
4. After a task reaches `cancelled` status and its `keepAlive` duration has elapsed, receivers **MAY** delete the task and its metadata.
5. Requestors **MAY** send `notifications/cancelled` at any time during task execution, including when the task is in `input_required` status. If a task is cancelled while in `input_required` status, receivers **SHOULD** also disregard any pending responses to associated requests.
6. Because notifications do not provide confirmation of receipt, requestors **SHOULD** continue to poll with `tasks/get` after sending a cancellation notification to confirm the task has transitioned to `cancelled` status. If the task does not transition to `cancelled` within a reasonable timeframe, requestors **MAY** assume the cancellation was not processed.

#### 4.9. Task Listing

1. Receivers **SHOULD** use cursor-based pagination to limit the number of tasks returned in a single response.
2. Receivers **MUST** include a `nextCursor` in the response if more tasks are available.
3. Requestors **MUST** treat cursors as opaque tokens and not attempt to parse or modify them.
4. If a task is retrievable via `tasks/get` for a requestor, it **MUST** be retrievable via `tasks/list` for that requestor.

#### 4.10 Task Deletion

1. Receivers **MAY** accept or reject delete requests for any task at their discretion.
2. If a receiver accepts a delete request, it **SHOULD** delete the task and all associated results and metadata.
3. Receivers **MAY** choose not to support deletion at all, or only support deletion for tasks in certain statuses (e.g., only terminal statuses).
4. Requestors **SHOULD** delete tasks containing sensitive data promptly rather than relying solely on `keepAlive` expiration for cleanup.

### 5. Message Flow

[https://github.com/modelcontextprotocol/modelcontextprotocol/issues/1686#issuecomment-3452378176](https://github.com/modelcontextprotocol/modelcontextprotocol/issues/1686#issuecomment-3452378176)

### 6. Data Types

#### Task

A task represents the execution state of a request. The task metadata includes:

* `taskId`: Unique identifier for the task
* `keepAlive`: Time in milliseconds that results will be kept available after completion
* `pollFrequency`: Suggested time in milliseconds between status checks
* `status`: Current state of the task execution

#### Task Status

Tasks can be in one of the following states:

* `submitted`: The request has been received and queued for execution
* `working`: The request is currently being processed
* `input_required`: The request is waiting on additional input from the requestor
* `completed`: The request completed successfully and results are available
* `failed`: The task lifecycle itself encountered an error, unrelated to the associated request logic
* `cancelled`: The request was cancelled before completion
* `unknown`: A terminal fallback state for unexpected error conditions when the receiver cannot determine the actual task state

#### Task Metadata

When augmenting a request with task execution, the `modelcontextprotocol.io/task` key is included in `_meta`:

```json theme={null}
{
  "modelcontextprotocol.io/task": {
    "taskId": "786512e2-9e0d-44bd-8f29-789f320fe840",
    "keepAlive": 60000
  }
}
```

Fields:

* `taskId` (string, required): Client-generated unique identifier for the task
* `keepAlive` (number, optional): Requested duration in milliseconds to retain results after completion

#### Task Creation Notification

When a receiver creates a task, it sends a `notifications/tasks/created` notification to signal that the task is ready for polling. The notification has empty params, with the task ID conveyed through the `modelcontextprotocol.io/related-task` metadata key:

```json theme={null}
{
  "jsonrpc": "2.0",
  "method": "notifications/tasks/created",
  "params": {
    "_meta": {
      "modelcontextprotocol.io/related-task": {
        "taskId": "786512e2-9e0d-44bd-8f29-789f320fe840"
      }
    }
  }
}
```

This notification enables requestors to begin polling without encountering race conditions where the task might not yet exist on the receiver.

#### Task Get Request

The `tasks/get` request retrieves the current state of a task:

```typescript theme={null}
{
  taskId: string; // The task identifier to query
}
```

#### Task Get Response

The `tasks/get` response includes:

```typescript theme={null}
{
  taskId: string; // The task identifier
  status: TaskStatus; // Current task state
  keepAlive: number | null; // Actual retention duration in milliseconds, null for unlimited
  pollFrequency?: number; // Suggested polling interval in milliseconds
  error?: string; // Error message if status is "failed"
}
```

#### Task Result Request

The `tasks/result` request retrieves the result of a completed task:

```typescript theme={null}
{
  taskId: string; // The task identifier to retrieve results for
}
```

#### Task Result Response

The `tasks/result` response returns the original result that would have been returned by the request:

```typescript theme={null}
{
  // The structure matches the result type of the original request
  // For example, a tools/call task would return CallToolResult structure
  [key: string]: unknown;
}
```

The result structure depends on the original request type. The receiver returns the same result structure that would have been returned if the request had been executed without task augmentation.

#### Task List Request

The `tasks/list` request retrieves a list of tasks:

```typescript theme={null}
{
  cursor?: string; // Optional cursor for pagination
}
```

#### Task List Response

The `tasks/list` response includes:

```typescript theme={null}
{
  tasks: Array<{
    taskId: string;           // The task identifier
    status: TaskStatus;       // Current task state
    keepAlive: number | null; // Retention duration in milliseconds, null for unlimited
    pollFrequency?: number;   // Suggested polling interval in milliseconds
    error?: string;           // Error message if status is "failed"
  }>;
  nextCursor?: string;        // Cursor for next page, absent if no more results
}
```

#### Related Task Metadata

All requests, responses, and notifications associated with a task **MUST** include the `modelcontextprotocol.io/related-task` key in `_meta`:

```json theme={null}
{
  "modelcontextprotocol.io/related-task": {
    "taskId": "786512e2-9e0d-44bd-8f29-789f320fe840"
  }
}
```

This associates messages with their originating task across the entire request lifecycle.

### 7. Error Handling

Tasks use two error reporting mechanisms:

1. **Protocol Errors**: Standard JSON-RPC errors for protocol-level issues
2. **Task Execution Errors**: Errors in the underlying request execution, reported through task status

#### 7.1. Protocol Errors

Receivers **MUST** return standard JSON-RPC errors for the following protocol error cases:

* Invalid or nonexistent `taskId` in `tasks/get`, `tasks/list`, or `tasks/result`: `-32602` (Invalid params)
* Invalid or nonexistent cursor in `tasks/list`: `-32602` (Invalid params)
* Request with a `taskId` that was already used for a different task (if the receiver validates task ID uniqueness): `-32602` (Invalid params)
* Attempting to retrieve result when task is not in `completed` status: `-32602` (Invalid params)
* Internal errors: `-32603` (Internal error)

Receivers **SHOULD** provide informative error messages to describe the cause of errors.

**Example: Task not found**

```json theme={null}
{
  "jsonrpc": "2.0",
  "id": 70,
  "error": {
    "code": -32602,
    "message": "Failed to retrieve task: Task not found"
  }
}
```

**Example: Task expired**

```json theme={null}
{
  "jsonrpc": "2.0",
  "id": 71,
  "error": {
    "code": -32602,
    "message": "Failed to retrieve task: Task has expired"
  }
}
```

> NOTE: Receivers are not obligated to retain task metadata indefinitely. It is compliant behavior for a receiver to return a "not-found" error if it has purged an expired task.

**Example: Result requested for incomplete task**

```json theme={null}
{
  "jsonrpc": "2.0",
  "id": 72,
  "error": {
    "code": -32602,
    "message": "Cannot retrieve result: Task status is 'working', not 'completed'"
  }
}
```

**Example: Duplicate task ID (if receiver validates uniqueness)**

```json theme={null}
{
  "jsonrpc": "2.0",
  "id": 73,
  "error": {
    "code": -32602,
    "message": "Task ID already exists: 786512e2-9e0d-44bd-8f29-789f320fe840"
  }
}
```

#### 7.2. Task Execution Errors

When the underlying request fails during execution, the task moves to the `failed` status. The `tasks/get` response **SHOULD** include an `error` field with details about the failure:

```typescript theme={null}
{
  taskId: string;
  status: "failed";
  keepAlive: number | null;
  pollFrequency?: number;
  error?: string;  // Description of what went wrong
}
```

**Example: Task with execution error**

```json theme={null}
{
  "jsonrpc": "2.0",
  "id": 4,
  "result": {
    "taskId": "786512e2-9e0d-44bd-8f29-789f320fe840",
    "status": "failed",
    "keepAlive": 30000,
    "error": "Tool execution failed: API rate limit exceeded"
  }
}
```

For tasks that wrap requests with their own error semantics (like `tools/call` with `isError: true`), the task should still reach `completed` status, and the error information is conveyed through the result structure of the original request type.

### 8. Security Considerations

#### 8.1. Task Isolation and Access Control

1. Receivers **SHOULD** scope task IDs to prevent unauthorized access:
   1. Bind tasks to the session that created them (if sessions are supported)
   2. Bind tasks to the authentication context (if authentication is used)
   3. Reject `tasks/get`, `tasks/list`, or `tasks/result` requests for tasks from different sessions or auth contexts
2. Receivers that do not implement session or authentication binding **SHOULD** document this limitation clearly, as task results may be accessible to any requestor that can guess the task ID.
3. Receivers **SHOULD** implement rate limiting on:
   1. Task creation to prevent resource exhaustion
   2. Task status polling to prevent denial of service
   3. Task result retrieval attempts
   4. Task listing requests to prevent denial of service

#### 8.2. Resource Management

> WARNING: Task results may persist longer than the original request execution time. For sensitive operations, requestors should carefully consider the security implications of extended result retention and may want to retrieve results promptly and request shorter `keepAlive` durations.

1. Receivers **SHOULD**:
   1. Enforce limits on concurrent tasks per requestor
   2. Enforce maximum `keepAlive` durations to prevent indefinite resource retention
   3. Clean up expired tasks promptly to free resources
2. Receivers **SHOULD**:
   1. Document maximum supported `keepAlive` duration
   2. Document maximum concurrent tasks per requestor
   3. Implement monitoring and alerting for resource usage

#### 8.3. Audit and Logging

1. Receivers **SHOULD**:
   1. Log task creation, completion, and retrieval events for audit purposes
   2. Include session/auth context in logs when available
   3. Monitor for suspicious patterns (e.g., many failed task lookups, excessive polling)
2. Requestors **SHOULD**:
   1. Log task lifecycle events for debugging and audit purposes
   2. Track task IDs and their associated operations

## Rationale

### Design Decision: Generic Task Primitive

The decision to implement tasks as a generic request augmentation mechanism (rather than tool-specific or method-specific) was made to maximize protocol simplicity and flexibility.

Tasks are designed to work with any request type in the MCP protocol, not just tool calls. This means that `resources/read`, `prompts/get`, `sampling/createMessage`, and any future request types can all be augmented with task metadata. This approach provides significant benefits over a tool-specific design.

From a protocol perspective, this design eliminates the need for separate task implementations per request type. Instead of defining different async patterns for tools versus resources versus prompts, a single set of task management methods (`tasks/get` and `tasks/result`) works uniformly across all request types. This uniformity reduces cognitive load for implementers and creates a consistent experience for applications using the protocol.

The generic design also provides implementation flexibility. Servers can choose which requests support task augmentation without requiring protocol changes or version negotiation. If a server doesn't support tasks for a particular request type, it simply ignores the task metadata and processes the request normally. This allows servers to add task support to requests incrementally, starting with high-value operations and expanding over time based on actual usage patterns.

Architecturally, tasks are treated as metadata rather than a separate execution model. They augment existing requests rather than replacing them. The original request/response flow remains intact—the request still gets a response eventually. Tasks simply provide an additional polling-based mechanism for result retrieval. This design ensures that related messages (such as elicitations during task execution) can be associated consistently via the `modelcontextprotocol.io/related-task` metadata key, regardless of the underlying request type.

### Design Decision: Metadata-Based Augmentation

Using `_meta` for task information rather than dedicated request parameters was chosen to maintain a clear separation of concerns between request semantics and execution tracking.

Task information is fundamentally orthogonal to request semantics. The task ID and keepAlive duration don't affect what the request does—they only affect how the result is retrieved and retained. A `tools/call` request performs the same operation whether or not it includes task metadata. The task metadata simply provides an alternative mechanism for accessing the result.

By placing task information in `_meta`, we create a clear architectural boundary between "what to execute" (request parameters) and "how to track execution" (task metadata). This boundary makes it easier for implementers to reason about the protocol. Request parameters define the operation being performed, while metadata provides orthogonal concerns like progress tracking, task management, and other execution-related information.

This approach also provides natural backward compatibility. Servers that don't support tasks can ignore the `_meta` content without breaking request processing. The request parameters remain valid and complete, so the operation can proceed normally. This means no protocol version negotiation is required—the new functionality is purely additive and non-disruptive.

SDKs can provide ergonomic abstractions over the task primitive while maintaining the separation of concerns, for example:

```typescript theme={null}
// === MCP SDK (Pseudocode based loosely on modelcontextprotocol/typescript-sdk) ===

/**
 * NEW: A request that resolves to a result, either directly or by polling a task.
 */
class PendingRequest<TResult> {
  constructor(readonly protocol: Protocol, readonly result: Promise<TResult>, readonly taskId?: string) {}

  /**
   * Waits for a result, calling onTaskStatus if provided and a task was created.
   */
  async result({ onTaskStatus }): Promise<TResult> => {
    if (!onTaskStatus || !this.taskId) {
      // No task listener or task ID provided, just block for the result
      return await result;
    }

    // Whichever is successful first (or a failure if all fail) is returned.
    return Promise.any([
      result, // Blocks for result
      (async () => {
        // Blocks for a notifications/tasks/created with the provided task ID
        await this.protocol.waitForTask(this.taskId);
        return await taskHandler(this.taskId);
      })(),
    ]);
  }

  /**
   * Encapsulates polling for a result, calling onTaskStatus after querying the task.
   */
  private async taskHandler({ onTaskStatus }): Promise<TResult> => {
    // Poll for completion
    let task: Task;
    do {
      task = await this.protocol.getTask(this.taskId);
      await onTaskStatus(task);
      await sleep(task.pollFrequency ?? DEFAULT_POLLING_INTERNAL);
    } while (!task.isTerminal());

    // Process result
    return await this.protocol.getTaskResult(this.taskId);
  }
}

/**
 * Simplified/partial client session implementation for illustration purposes.
 * Extends a base class it shares with the server.
 */
class Client extends Protocol {
  /**
   * Existing request method, but with most implementation refactored to beginCallTool
   */
  async callTool<TResult>(
    params: CallToolRequest['params'],
    resultSchema: Schema<TResult>,
  ) {
    // Existing request methods can be changed to reuse new methods exposed for
    // separating request/response flows.
    const request = await this.beginCallTool(params, resultSchema);
    return request.result();
  }

  /**
   * NEW: Low-level method that starts a tool call and returns a PendingRequest
   * object for more granular control.
   */
  async beginCallTool<TResult>(
    params: CallToolRequest['params'],
    resultSchema: Schema<TResult>,
  ) {
    const request = await this.beginRequest({ method: 'tools/call', params }, resultSchema, options);
    return request;
  }
}

// === HOST APPLICATION ===

// Begin a tool call with task support
const pending: PendingRequest<CallToolResult> = await client.beginCallTool(
  {
    name: "analyze_dataset",
    arguments: { dataset: "large_file.csv" },
  },
  CallToolResultSchema,
  {
    keepAlive: 3600000,
  },
);

// Client code can assume tasks are supported, and the fallback case can be handled internally
const result = await pending.result({
  onTaskStatus: async (task) => {
    await sendLatestStateSomewhere(task);
  },
});
```

As the design does not alter the basic request semantics, the existing form would continue to work as well:

```typescript theme={null}
const result = await client.callTool(
  {
    name: "analyze_dataset",
    arguments: { dataset: "large_file.csv" },
  },
  CallToolResultSchema,
);
```

### Design Decision: Client-Generated Task IDs

The choice to have clients generate task IDs rather than having servers assign them provides several critical benefits:

**Idempotency and Fault Tolerance:**
The primary benefit is enabling idempotent task creation. When a client generates the task ID, it can safely retry a task-augmented request if it doesn't receive a response, knowing that the server will recognize the duplicate task ID and return an error. This is essential for reliable operation over unreliable networks:

* If a request times out, the client can safely retry without creating duplicate tasks
* If a connection drops before the response arrives, the client can reconnect and retry
* The server validates task ID uniqueness and returns an error for duplicates, confirming whether the task was created

With server-generated task IDs, a timeout or connection failure creates uncertainty—the client doesn't know whether the task was created, and has no safe way to retry without potentially creating duplicate tasks.

**Simplicity for Clients:**
Client-generated task IDs simplify the client's implementation by eliminating the need to correlate the initial response with a task identifier. The client can immediately begin polling for task status using the task ID it generated, without needing to parse the response to extract a server-assigned identifier. This is particularly valuable for asynchronous programming models where the client may want to store the task ID before the response arrives.

**Trade-offs for Servers:**
The main trade-off is that servers wrapping existing workflow systems with their own task identifiers will generally handle this by maintaining a mapping between the client-provided task IDs and the underlying system's identifiers. For example, an MCP server wrapping AWS Step Functions might receive a client-generated task ID like `"client-abc-123"` and need to track that it corresponds to Step Functions execution ARN `"arn:aws:states:...:exec-xyz"`.

This requires:

* Persistent storage for the task ID mapping (typically a simple key-value store)
* Maintaining the mapping for the task's keepAlive duration
* Handling mapping lookups for task status and result retrieval

However, this complexity is typically minor compared to the overall work of integrating an existing workflow system into MCP. Most workflow systems already require state management for tracking execution, and maintaining a task ID mapping is a straightforward addition. The mapping structure is simple (client task ID maps to an internal identifier), and can be implemented using existing databases or key-value stores such a server likely already uses for other state management.

### Design Decision: Task Creation Notification

The decision to use a `notifications/tasks/created` notification rather than altering the response semantics (as #1391 proposed) acknowledges the asynchronous nature of task creation and enables efficient race patterns between task-based polling and traditional request/response flows.

When a server creates a task, it must signal to the client that the task is ready for polling. There are at least two possible approaches: (1) the initial request could return synchronously with task metadata, or (2) the server could send a notification. This proposal uses notifications for several key reasons:

1. Notifications enable fire-and-forget request processing. The server can accept the request, begin processing it, and send the notification once the task is created, without needing to block the initial request/response cycle. This is particularly important for servers that dispatch work to background systems or queues—they can acknowledge the request immediately and send the notification once the background system confirms task creation.
2. Notifications support the race pattern that enables graceful degradation. Clients can race between waiting for the original request's response and waiting for the `notifications/tasks/created` notification. If the server doesn't support tasks, no notification arrives and the original response wins. If the server does support tasks, the notification typically arrives first (or approximately simultaneously), enabling polling to begin. A synchronous response would force clients to wait for the response before knowing whether to poll or not.
3. Notifications avoid ambiguity with existing protocol semantics. If the initial request response included task metadata and the client then polled for results, it would change the implied meaning of existing notification types:
   1. **Progress notifications**: The current MCP specification requires that progress notifications reference tokens that "are associated with an in-progress operation." While "operation" is not formally defined, the implied understanding is that an operation is bounded by a request/response pair—progress notifications stop when the response is sent. With a synchronous response containing task metadata, progress notifications would need to continue while the task executes, expanding the implied meaning of "operation" to include asynchronous tasks that outlive the original request/response cycle. The notification-based approach avoids this semantic expansion by keeping progress notifications tied to the initial request's lifecycle, while future task-based progress can be cleanly associated via `modelcontextprotocol.io/related-task` metadata. We recommend that a future SEP clarify the definition of "operation" in the progress specification.
   2. **Cancellation semantics**: With the notification-based approach, `notifications/cancelled` clearly targets the original request ID and causes the associated task to move to `cancelled` status, maintaining a clean separation between request cancellation and task lifecycle management.

While the notification is required by the specification for servers that create tasks, there are edge cases where it may be unavailable:

* **sHTTP without stream support**: In environments where either the client or the server does not support SSE streams, notifications cannot be delivered. In such cases, clients may choose to proactively poll with `tasks/get` using exponential backoff, though this is nonstandard and may result in unnecessary polling attempts if the server doesn't support tasks.
* **Degraded connection scenarios**: If the notification is lost in transit, clients should implement reasonable timeout behavior and fall back to the original response.

The standard and recommended approach is to wait for the `notifications/tasks/created` notification before beginning polling. Proactive polling without waiting for the notification should be considered a fallback mechanism for constrained environments only.

### Design Decision: No Capabilities Declaration

Unlike other protocol features such as tools, resources, and prompts, tasks do not require capability negotiation. This decision was made to enable graceful degradation and per-request flexibility.

Task support can be determined implicitly through usage rather than explicitly through capability declarations. When a client sends a task-augmented request, the server will process it according to its capabilities. If the server doesn't support tasks for that request type, it simply ignores the task metadata and returns the result normally through the original request/response flow. The client can then detect the lack of task support by attempting to call `tasks/get` and handling any errors that result.

This approach eliminates the need for complex handshakes or feature detection protocols. Clients can optimistically try task augmentation and gracefully fall back to direct response handling if needed. This makes the protocol more resilient and easier to implement.

Additionally, this design provides per-request flexibility that would be difficult to express through capabilities. A server might support tasks on some request types but not others, or support might vary based on runtime conditions such as resource availability or load. Requiring granular capability declarations per request type would significantly complicate the protocol without providing substantial benefits. The implicit detection model is simpler and more flexible.

### Alternative Designs Considered

**Tool-Specific Async Execution:**
An earlier version of this proposal (#1391) focused specifically on tool calls, introducing an `invocationMode` field on tool definitions to mark tools as supporting synchronous, asynchronous, or both execution modes. This approach would have added dedicated fields to the tool call request and response structures, with server-side capability declarations to indicate support for async tool execution.

While this design would have addressed the immediate need for long-running tool calls, it was rejected in favor of the more general task primitive for several reasons. First, it artificially limited the async execution pattern to tools when other request types have similar needs. Resources can be expensive to read, prompts can require complex processing, and sampling requests may involve lengthy user interactions. Creating separate async patterns for each request type would lead to protocol fragmentation and inconsistent implementation patterns.

Second, the tool-specific approach required more complex capability negotiation and version handling. Servers would need to filter tool lists based on client capabilities, and SDKs would need to manage different invocation patterns for sync versus async tools. This complexity would ripple through every layer of the implementation stack.

Finally, the tool-specific design didn't address the broader architectural need for deferred result retrieval across all MCP request types. By generalizing to a task primitive that augments any request, this proposal provides a consistent pattern that can be applied uniformly across the protocol. More importantly, this foundation is extensible to future protocol messages and features such as subtasks, making it a more appropriate building block for the protocol's evolution.

**Transport-Layer Solutions:**
An alternative approach would be to solve for this purely at the transport layer, without introducing a new data-layer primitive. Several proposals (#1335, #1442, #1597) address transport-specific concerns such as connection resilience, request retry semantics, and stream management for sHTTP. These are valuable improvements that can mitigate many scaling and reliability challenges associated with requests that may take extended time to complete.

However, transport-layer solutions alone are insufficient for the use cases this SEP addresses. Even with perfect transport-layer reliability, several data-layer concerns remain:

First, servers and clients need a way to communicate expectations about execution patterns. Without this, host applications cannot make informed decisions about UX patterns—should they block, show a spinner, or allow the user to continue working? An annotation alone could signal that a request might take extended time, but provides no mechanism to actively check status or retrieve results later.

Second, transport-layer solutions cannot provide visibility into the execution state of a request that is still in progress. If a request stops sending progress notifications, the client cannot distinguish between "the server is doing expensive work" and "the request was lost." Transport-level retries can confirm the connection is alive, but cannot answer "is this specific request still executing?" This visibility is critical for operations where users need confidence their work is progressing.

Third, different transports would require different mechanisms for these concerns. The sHTTP proposals adjust stream management and retry semantics to fulfill these requirements, but stdio has no equivalent extension points. This creates transport-specific fragmentation where implementers must solve the same problems differently depending on their choice of transport. Data-layer operations provides consistent semantics across all transports.

Finally, deferred result retrieval and active status checks are data-layer concerns that cannot be addressed by transport improvements alone. The ability to retrieve a result multiple times, specify retention duration, and handle cleanup is orthogonal to how the underlying messages are delivered.

**Resource-Based Approaches:**
Another possible approach would be to leverage existing MCP resources for tracking long-running operations. For example, a tool could return a linked resource that communicates operation status, and clients could subscribe to that resource to receive updates when the operation completes. This would allow servers to represent task state using the resource primitive, potentially with annotations for suggested polling frequency.

While this approach is technically feasible and servers remain free to adopt such conventions, it suffers from similar limitations as the tool-splitting pattern described in the Motivation section. Like the `start_tool` and `get_tool` convention, a resource-based tracking system would be convention-based rather than standardized, creating several challenges:

The most fundamental issue is the lack of a consistent way for clients to distinguish between ordinary resources (meant to be exposed to models) and status-tracking resources (meant to be polled by the application). Should a status resource be presented to the model? How should the client correlate a returned resource with the original tool call? Without standardization, different servers would implement different conventions, forcing clients/hosts/models to handle each server's particular approach. Extending resources with task-like semantics (such as polling frequency, keepalive durations, and explicit status states) would create a new and distinct purpose for resources that would be difficult to distinguish from their existing purpose as model-accessible content.

The resource subscription model has one additional issue: as it is push-based, it requires clients to wait for notifications of resource changes rather than actively polling for status. While this works for some use cases, it doesn't address scenarios where clients need to actively check status—for example, proactively and deterministically checking if work is still progressing, which is the original intent of this proposal.

The task primitive addresses these concerns by providing a standardized, protocol-level mechanism specifically designed for this use case, with consistent semantics that any client can leverage without host applications needing to understand server-specific conventions. While resource-based tracking remains possible for servers that prefer it and/or are already using it, this SEP provides a first-class alternative that solves the broader set of requirements identified previously.

### Backward Compatibility

This SEP introduces **no backward incompatibilities**. All existing MCP functionality remains unchanged:

**Compatibility Guarantees:**

* Existing requests work identically with or without task metadata
* Servers that don't understand tasks process requests normally
* No protocol version negotiation required
* No capability declarations needed

**Graceful Degradation:**

* Clients race between waiting for the original request's response and waiting for the `notifications/tasks/created` notification followed by polling
* Whichever completes first (original response or task-based retrieval) is used by the client
* If a server doesn't support tasks, no `notifications/tasks/created` is sent, and the original request's response is used
* If a server supports tasks, the `notifications/tasks/created` notification is sent, enabling the client to begin polling for results
* This race pattern ensures graceful degradation without requiring capability negotiation or version detection
* Partial support is possible—servers can support tasks on some requests but not others

**Adoption Path:**

* Servers can implement task support incrementally, starting with high-value request types
* Clients can opportunistically use tasks where supported
* No coordination required between client and server updates

## Future Work

The task primitive introduced in this SEP provides a foundation for several important extensions that will enhance MCP's workflow capabilities.

### Push Notifications

While this SEP focuses on client-driven polling, future work could introduce server-initiated notifications for task state changes. This would be particularly valuable for operations that take hours or longer, where continuous polling becomes impractical.

A notification-based approach would allow servers to proactively inform clients when:

* A task completes or fails
* A task reaches a milestone or significant state transition
* A task requires input (complementing the `input_required` status)

This could be implemented through webhook-style mechanisms or persistent notification channels, depending on the transport capabilities. The proposed task ID and status model provides the necessary infrastructure for servers to identify which tasks warrant notifications and for clients to correlate notifications with their outstanding tasks.

### Intermediate Results

The current task model returns results only upon completion. Future extensions could enable tasks to report intermediate results or progress artifacts during execution. This would support use cases where servers can produce partial outputs before final completion, such as:

* Streaming analysis results as they become available
* Reporting completed phases of multi-step operations
* Providing preview data while full processing continues

Intermediate results would build on the proposed task ID association mechanism, allowing servers to send multiple result notifications or response messages tied to the same task ID throughout its lifecycle.

### Nested Task Execution

A significant future enhancement is support for hierarchical task relationships, where a task can spawn subtasks as part of its execution. This would enable complex, multi-step workflows orchestrated by the server.

In a nested task model, a server could:

* Create subtasks in response to a parent task reaching a state that requires additional operations
* Communicate subtask requirements to the client, potentially including required tool calls or sampling requests
* Track subtask completion and use subtask results to advance the parent task
* Maintain provenance through task ID hierarchies, showing the relationship between parent and child tasks

For example, a complex analysis task might spawn several subtasks for data gathering, each represented by its own task ID but associated with the parent task. The parent task would remain in a pending state (potentially in a new `tool_required` status) until all required subtasks complete.

This hierarchical model would support sophisticated server-controlled workflows while maintaining the client's ability to monitor and retrieve results at any level of the task tree.

<details>
  <summary>Example nested task flow</summary>

  ```mermaid theme={null}
  sequenceDiagram
      participant C as Client
      participant S as Server

      Note over C,S: Client Creates Parent Task
      C->>S: tools/call "deploy_application"<br/>_meta: {taskId: "deploy-123"}
      S--)C: notifications/tasks/created

      C->>S: tasks/get (taskId: "deploy-123")
      S->>C: status: working

      Note over S: Server determines subtasks needed

      Note over C,S: Server Responds with Subtask Requirements
      C->>S: tasks/get (taskId: "deploy-123")
      S->>C: status: working<br/>childTasks: [{<br/>  taskId: "build-456",<br/>  toolName: "run_build",<br/>  arguments: {...}<br/>}, {<br/>  taskId: "test-789",<br/>  toolName: "run_tests",<br/>  arguments: {...}<br/>}]

      Note over C: Client initiates subtasks

      C->>S: tools/call "run_build"<br/>_meta: {taskId: "build-456", parentTaskId: "deploy-123"}
      S--)C: notifications/tasks/created

      C->>S: tools/call "run_tests"<br/>_meta: {taskId: "test-789", parentTaskId: "deploy-123"}
      S--)C: notifications/tasks/created

      Note over C: Client polls subtasks

      C->>S: tasks/get (taskId: "build-456")
      S->>C: status: completed

      C->>S: tasks/get (taskId: "test-789")
      S->>C: status: completed

      Note over S: All subtasks complete, parent continues

      C->>S: tasks/get (taskId: "deploy-123")
      S->>C: status: completed

      C->>S: tasks/result (taskId: "deploy-123")
      S->>C: Deployment complete
  ```

  **Potential Data Model Extensions:**
  The task status response could be extended to include parent and child task relationships:

  ```typescript theme={null}
  {
    taskId: string;
    status: TaskStatus;
    keepAlive: number | null;
    pollFrequency?: number;
    error?: string;

    // Extensions for nested tasks
    parentTaskId?: string;        // ID of parent task, if this is a subtask
    childTasks?: Array<{          // Subtasks required by this task
      taskId: string;             // Pre-generated task ID for the subtask
      toolName: string;           // Tool to call for this subtask
      arguments?: object;         // Arguments for the tool call
    }>;
  }
  ```

  This would allow clients to:

  * Discover subtasks required by a parent task through the `childTasks` array
  * Initiate the required subtask tool calls using the pre-generated task IDs and provided arguments
  * Navigate the task hierarchy by following parent/child relationships via `parentTaskId`
  * Monitor all subtasks by polling each child task ID
  * Wait for all subtasks to complete before checking parent task completion

  The existing task metadata and status lifecycle are designed to be forward-compatible with these extensions.
</details>