# SEP-1699: Support SSE polling via server-side disconnect
Source: https://modelcontextprotocol.io/seps/1699-support-sse-polling-via-server-side-disconnect

Support SSE polling via server-side disconnect

Final

Standards Track

> [!NOTE]
>
> This SEP has reached Final status and is preserved as a historical record of
> the design as accepted. Changes made to the protocol after finalization are
> not reflected here. Refer to the [current
> specification](/specification/latest) and its changelog for authoritative
> requirements.

| Field | Value |
| - | - |
| **SEP** | 1699 |
| **Title** | Support SSE polling via server-side disconnect |
| **Status** | Final |
| **Type** | Standards Track |
| **Created** | 2025-10-22 |
| **Author(s)** | Jonathan Hefner ([@jonathanhefner](https://github.com/jonathanhefner)) |
| **Sponsor** | None |
| **PR** | [#1699](https://github.com/modelcontextprotocol/modelcontextprotocol/pull/1699) |

***

## Abstract

This SEP proposes changes to the Streamable HTTP transport in order to mitigate issues regarding long-running connections and resumability.

## Motivation

The Streamable HTTP transport spec [does not allow](https://github.com/modelcontextprotocol/modelcontextprotocol/blob/04c6e1f0ea6544c7df307fb2d7c637efe34f58d3/docs/specification/draft/basic/transports.mdx?plain=1#L109-L111) servers to close a connection while computing a result. In other words, barring client-side disconnection, servers must maintain potentially long-running connections.

## Specification

When a server starts an SSE stream, it MUST immediately send an SSE event consisting of an [`id`](https://html.spec.whatwg.org/multipage/server-sent-events.html#:~:text=field%20name%20is%20%22id%22) and an empty [`data`](https://html.spec.whatwg.org/multipage/server-sent-events.html#:~:text=field%20name%20is%20%22data%22) string in order to prime the client to reconnect with that event ID as the `Last-Event-ID`.

Note that the SSE standard explicitly [permits setting `data` to an empty string](https://html.spec.whatwg.org/multipage/server-sent-events.html#:~:text=data%20buffer%20is%20an%20empty%20string), and says that the appropriate client-side handling is to record the `id` for `Last-Event-ID` but otherwise ignore the event (i.e., not call the event handler callback).

At any point after the server has sent an event ID to the client, the server MAY disconnect at will. Specifically, [this part of the MCP spec](https://github.com/modelcontextprotocol/modelcontextprotocol/blob/04c6e1f0ea6544c7df307fb2d7c637efe34f58d3/docs/specification/draft/basic/transports.mdx?plain=1#L109-L111) will be changed from:

> The server **SHOULD NOT** close the SSE stream before sending the JSON-RPC *response* for the received JSON-RPC *request*

To:

> The server **MAY** close the connection before sending the JSON-RPC *response* if it has sent an SSE event with an event ID to the client

If a server disconnects, the client will interpret the disconnection the same as a network failure, and will attempt to reconnect. In order to prevent clients from reconnecting / polling excessively, the server SHOULD send an SSE event with a [`retry`](https://html.spec.whatwg.org/multipage/server-sent-events.html#:~:text=field%20name%20is%20%22retry%22) field indicating how long the client should wait before reconnecting. Clients MUST respect the `retry` field.

## Rationale

Servers may disconnect at will, avoiding long-running connections. Sending a `retry` field will prevent the client from hammering the server with inappropriate reconnection attempts.

## Backward Compatibility

* **New Client + Old Server**: No changes. No backward incompatibility.
* **Old Client + New Server**: Client should interpret an at-will disconnect the same as a network failure. `retry` field is part of the SSE standard. No backward incompatibility if client already implements proper SSE resuming logic.

## Additional Information

This SEP supersedes (in part) [SEP-1335](https://github.com/modelcontextprotocol/modelcontextprotocol/issues/1335).