# SEP-1730: SDKs Tiering System
Source: https://modelcontextprotocol.io/seps/1730-sdks-tiering-system

SDKs Tiering System

Final

Standards Track

> [!NOTE]
>
> This SEP has reached Final status and is preserved as a historical record of
> the design as accepted. Changes made to the protocol after finalization are
> not reflected here. Refer to the [current
> specification](/specification/latest) and its changelog for authoritative
> requirements.

| Field | Value |
| - | - |
| **SEP** | 1730 |
| **Title** | SDKs Tiering System |
| **Status** | Final |
| **Type** | Standards Track |
| **Created** | 2025-10-29 |
| **Author(s)** | Inna Harper, Felix Weinberger |
| **Sponsor** | None |
| **PR** | [#1730](https://github.com/modelcontextprotocol/modelcontextprotocol/pull/1730) |

***

## Abstract

This SEP proposes a tiering system for Model Context Protocol (MCP) SDKs to establish clear expectations for feature support, maintenance commitments, and quality standards. The system defines three tiers of SDK support with objective, measurable criteria for classification.

## Motivation

The MCP ecosystem needs SDK harmonization to help users make informed decisions. Users currently face challenges:

* **Feature Support Uncertainty**: No standardized way to know which SDKs support specific MCP features (OAuth, client/server/system features, like sampling, transports)
* **Maintenance Expectations**: Unclear commitment levels for bug fixes, security patches, and feature updates
* **Implementation Timelines**: No visibility into when SDKs will support new protocol versions and features

## Specification

### Tier Definitions

#### Tier 1: fully supported

SDKs in this tier provides full protocol implementation and is well supported

**Requirements:**

* **Feature complete and full support of the protocol**
  * All conformance tests pass
  * New protocol features before the new spec version release. (There is two week window between Release Candidate and the new protocol version release)
* **SDK maintenance**
  * Acknowledge and triage issues within two business days
  * Resolve security and critical bugs within seven days
  * Stable release and SDK versioning clearly documented
* **Documentation**
  * Comprehensive documentation with examples for all features
  * Published dependency update policy

#### Tier 2: commitment to be fully supported

SDKs with established implementations actively working toward full protocol support.

**Requirements:**

* **Feature complete and full support of the protocol**
  * 80% of conformance tests pass
  * New protocol features implemented within six months
* **SDK maintenance**
  * Active issue tracking and management
  * At least one stable release
* **Documentation**
  * Basic documentation covering core features
  * Published dependency update policy
* **Commitment to move to Tier1**
  * Published roadmap showing intent to achieve Tier 1 or, if SDK will remain in Tier 2 indefinitely, a transparent roadmap about the direction of the SDK and reasons for not being feature complete

#### Tier 3: Experimental

Early-stage or specialized SDKs exploring the protocol space.

**Characteristics:**

* No feature completeness guarantees
* No stable release requirement
* May focus on specific use cases or experimental features
* No timeline commitments for updates
* Suitable for niche implementations that may remain at this tier

### Conformance Testing

All SDKs must undergo conformance testing using protocol trace validation: for details see [Conformance Testing RFC (forthcoming)](https://github.com/modelcontextprotocol/modelcontextprotocol/issues/1627). This SEP is not focusing on Conformance testing. For the initial version of tiering, we will go with the simplified version where we would have an Example server for each SDK and run simplified conformance tests against those.

```mermaid theme={null}
sequenceDiagram
    participant SDK
    participant Test Suite
    participant Validator

    Test Suite->>SDK: Execute test scenario
    SDK->>Test Suite: Protocol messages
    Test Suite->>Validator: Submit trace
    Validator->>Test Suite: Compliance report
    Test Suite->>SDK: Pass/Fail result
```

**Compliance Scoring:**

* SDKs receive a percentage score based on test results
* Scores can be displayed as badges (e.g., "90% MCP Compliant")
* Tier 1: 100% compliance required
* Tier 2: 80% compliance required
* Tier 3: No minimum requirement

### Tier Advancement Process

1. **Self-Assessment:** Maintainers evaluate their SDK against tier criteria
2. **Application:** Submit tier advancement request with evidence
3. **Review:** Community review period (2 weeks)
4. **Validation:** Automated conformance testing, github stats on issues
5. **Decision:** Tier assignment by MCP maintainers

### Tier Relegation Process

1. **Auto validation:**
   1. compliance tests continuously not passing for four week for Tier 1
   2. 20% of compliance tests continuously not passing for four week for Tier 2
2. Issues:
   1. Issues are not addressed within two months

### Requirements matrix

| Feature | SDK A | SDK B | SDK C |
| :- | :- | :- | :- |
| **Protocol Features support (Conformance tests)** | 85% | 60%% | 100% |
| **GitHub support stats** | 10 days | 100 days | 5 days |
| **Documentation (self reported)** | Good | Minimal | Good |
| **Tier (computed from above)** | Tier 2 | Tier 3 | Tier 1 |

## Rationale

### Why Three Tiers?

* **Tier 1** ensures users have well supported, fully-featured SDK
* **Tier 2** provides a clear pathway for improving SDKs
* **Tier 3** allows experimentation without creating barriers to entry

### Why Time-Based Commitments?

While the community raised concerns about rigid timelines, they provide:

* Clear expectations for users
* Measurable goals for maintainers
* Flexibility through tier progression

### Why Not Just Feature Matrices?

Feature matrices alone don't communicate:

* Maintenance commitment
* Quality standards
* Support expectations

The tiering system combines feature support with quality guarantees.

## Alternatives Considered

### 1. Feature Matrix Only

**Rejected because:** Doesn't communicate maintenance commitments or quality standards

### 2. Percentage-Based Scoring

**Rejected because:** Too granular and doesn't capture qualitative aspects like support

### 3. Properties-Based System

**Rejected because:** Multiple overlapping properties could confuse users

### 4. Latest Version Listing Only

**Rejected because:** Simply listing "supports MCP date" fails to capture critical information:

* Version support may be incomplete (e.g., supports \<date> except OAuth)
* No indication of maintenance commitment or issue response times
* Lacks information about security patch timelines
* Doesn't communicate dependency update policies
* Version numbers alone don't indicate production readiness

### 5. No Formal System

**Rejected because:** Current ad-hoc approach creates uncertainty for users

## Backward Compatibility

This proposal introduces a new classification system with no breaking changes:

* Existing SDKs continue to function
* Classification is opt-in initially
* Grace period for existing SDKs to achieve tier status

## Security Implications

* Tier 1 SDKs must address security issues within 7 days
* All tiers encouraged to follow security best practices
* Conformance tests include security validation

## Implementation Plan

* [ ] Finalize simplified conformance test suite - Nov 4, 2025
* [ ] SDK maintainers self-assess and apply for tiers - Nov 14, 2025
* [ ] Initial tier assignments - before the November spec release
* [ ] Implement full compliance tests
* [ ] Implement automatic issue tracking analysis for SDKs

## Community Impact

### SDK Maintainers

* Clear goals for improvement
* Recognition for quality implementations
* Structured pathway for advancement

### SDK Users

* Informed selection of SDKs
* Clear expectations for support
* Confidence in tier 1 implementations

### Ecosystem

* Improved overall SDK quality
* Standardized feature support
* Healthy competition between implementations

## References

* [SDK Maintainer Meeting Notes (#1648)](https://github.com/modelcontextprotocol/modelcontextprotocol/issues/1648)
* [SDK Harmonization Goals (#1444)](https://github.com/modelcontextprotocol/modelcontextprotocol/issues/1444)
* [Conformance Testing SEP (DRAFT)](https://github.com/modelcontextprotocol/modelcontextprotocol/issues/1627)

## Appendix

### Simplified conformance tests

While we are working on a [comprehensive proposal for conformance testing](https://github.com/modelcontextprotocol/modelcontextprotocol/issues/1627) which will take some time to implement, we want to move forward with at least some automated way to check if SDK has a full set of features. We will start from Servers features set, as we have many more servers than clients and the vast majority of developers using SDKs are Server implementers.

The most straightforward approach is to have an Example Server for each SDK, similar to to [Everything Server](https://github.com/modelcontextprotocol/servers/tree/main/src/everything). Then we will have Conformance Test Client with all the test cases we want to be able to test, for example:

* execute “hello world” tool
* Get prompt
* Get completion
* Get resource template
* Receive notifications

**What is needed form SDKs maintainers:** implement everything server based on a spec. Spec will look like:

* Tool “say_hello” to return simple text
* Tool “show_image” to return and image
* Tool “tool_with_logging” to return structured output in a format \<> and log three events: start, process, end
* Tool "tool_with_notifications" to return structured output in a format \<> and have two notifications \<>

Given well defined spec for the server and SDK documentation, it should be easy to implement it with the help of any coding agent. We want to check it into each SDKs repo as it will serve as an example for server implementers.

Once each SDK has an Everything server, we will run the Conformance Test Client against it.