# SEP-1850: PR-Based SEP Workflow
Source: https://modelcontextprotocol.io/seps/1850-pr-based-sep-workflow

PR-Based SEP Workflow

Final

Process

> [!NOTE]
>
> This SEP has reached Final status and is preserved as a historical record of
> the design as accepted. Changes made to the protocol after finalization are
> not reflected here. Refer to the [current
> specification](/specification/latest) and its changelog for authoritative
> requirements.

| Field | Value |
| - | - |
| **SEP** | 1850 |
| **Title** | PR-Based SEP Workflow |
| **Status** | Final |
| **Type** | Process |
| **Created** | 2025-11-20 |
| **Accepted** | 2025-11-28, 8 Yes, 0 No, 0 Absent per vote in Discord. |
| **Author(s)** | Nick Cooper ([@nickcoai](https://github.com/nickcoai)), David Soria Parra ([@davidsp](https://github.com/davidsp)) |
| **Sponsor** | David Soria Parra ([@davidsp](https://github.com/davidsp)) |
| **PR** | [#1850](https://github.com/modelcontextprotocol/modelcontextprotocol/pull/1850) |

***

## Abstract

This SEP formalizes the pull request-based SEP workflow that stores proposals as markdown files in the `seps/` directory of the Model Context Protocol specification repository. The workflow assigns SEP numbers from pull request numbers, maintains version history in Git, and replaces the previous GitHub Issues-based process. This establishes a file-based approach as the canonical way to author, review, and accept SEPs.

## Motivation

The issue-based SEP process introduced several challenges:

* **Dispersed content**: Proposal content was scattered across GitHub issues, linked documents, and pull requests, making review and archival difficult.
* **Difficult collaboration**: Maintaining long-form specifications in issue bodies made iterative edits and multi-contributor collaboration harder.
* **Limited version control**: GitHub issues don't provide the same version control capabilities as Git-managed files.
* **Unclear status management**: The process lacked clear mechanisms for tracking status transitions and ensuring consistency between different sources of truth.

A file-based workflow addresses these issues by:

* Keeping every SEP in version control alongside the specification itself
* Providing Git's built-in review tooling, history, and searchability
* Linking SEP numbers to pull requests to eliminate manual bookkeeping
* Surfacing all discussion in the pull request thread
* Using PR labels in conjunction with file status for better discoverability

## Specification

### 1. Canonical Location

* Every SEP lives in `seps/{NUMBER}-{slug}.md` in the specification repository
* The SEP number is always the pull request number that introduces the SEP file
* The `seps/` directory serves as the single source of truth for all SEPs

### 2. Author Workflow

1. **Draft the proposal** in `seps/0000-{slug}.md` using `0000` as a placeholder number
2. **Open a pull request** containing the draft SEP and any supporting materials
3. **Request a sponsor** from the Maintainers list; tag potential sponsors from [MAINTAINERS.md](https://github.com/modelcontextprotocol/modelcontextprotocol/blob/main/MAINTAINERS.md)
4. **After the PR number is known**, amend the commit to rename the file to `{PR-number}-{slug}.md` and update the header (`SEP-{PR-number}` and `PR: #{PR-number}`)
5. **Wait for sponsor assignment**: Once a sponsor agrees, they will assign themselves and update the status to `Draft`

### 3. Sponsor Responsibilities

A Sponsor is a Core Maintainer or Maintainer who champions the SEP through the review process. The sponsor's responsibilities include:

* **Reviewing the proposal** and providing constructive feedback
* **Requesting changes** based on community input
* **Managing status transitions** by:
  * Ensuring that the `Status` field in the SEP markdown file is accurate
  * Applying matching PR labels to keep them in sync with the file status
  * Communicating status changes via PR comments
* **Initiating formal review** when the SEP is ready (moving from `Draft` to `In-Review`)
* **Raising to Core-Maintainers** ensuring the SEP is presented at the Core Maintainer meeting and that author and sponsor present.
* **Ensuring quality standards** are met before advancing the proposal
* **Tracking implementation** progress and ensuring reference implementations are complete before `Final` status

### 4. Review Flow

Status progression follows: `Draft → In-Review → Accepted → Final`

Additional terminal states: `Rejected`, `Withdrawn`, `Superseded`, `Dormant`

**Dormant status**: If a SEP does not find a sponsor within six months, Core Maintainers may close the PR and mark the SEP as `dormant`.

Reference implementations must be tracked via linked pull requests or issues and must be complete before marking a SEP as `Final`.

### 5. Documentation

* `docs/community/sep-guidelines.mdx` serves as the contributor-facing instructions
* `seps/README.md` provides the concise reference for formatting, naming, sponsor responsibilities, and acceptance criteria
* Both documents must reflect this workflow and be kept in sync

### 6. SEP File Structure

Each SEP must include:

```markdown theme={null}
# SEP-{NUMBER}: {Title}

- **Status**: Draft | In-Review | Accepted | Rejected | Withdrawn | Final | Superseded | Dormant
- **Type**: Standards Track | Informational | Process
- **Created**: YYYY-MM-DD
- **Author(s)**: Name <email> (@github-username)
- **Sponsor**: @github-username (or "None" if seeking sponsor)
- **PR**: https://github.com/modelcontextprotocol/specification/pull/{NUMBER}

## Abstract

## Motivation

## Specification

## Rationale

## Backward Compatibility

## Security Implications

## Reference Implementation
```

### 7. Status Management via PR Labels

To improve discoverability and filtering:

* Sponsors must apply PR labels that match the SEP status (`draft`, `in-review`, `accepted`, `final`, etc.)
* Both the markdown `Status` field and PR labels should be kept in sync
* The markdown file serves as the canonical record (versioned with the proposal)
* PR labels enable easy filtering and searching for SEPs by status
* Only sponsors should modify status fields and labels; authors should request changes through their sponsor

### 8. Legacy Considerations

* Contributors may optionally open a GitHub Issue for early discussion, but the authoritative SEP text lives in `seps/`
* Issues should link to the relevant file once a pull request exists
* SEP numbers are derived from PR numbers, not issue numbers

## Rationale

### Why File-Based?

Storing SEPs as files keeps authoritative specs versioned with the code, mirroring successful processes used by PEPs (Python Enhancement Proposals) and other standards bodies. This approach:

* Provides built-in version control via Git
* Enables standard code review workflows
* Maintains clear history of all changes
* Supports multi-contributor collaboration
* Integrates naturally with the specification repository

### Why PR Numbers?

Using pull request numbers:

* Eliminates race conditions around manual numbering
* Creates natural traceability between proposal and discussion
* Prevents number conflicts
* Simplifies the contribution process
* Maintains a single discussion thread for review

### Why PR Labels?

Adding PR labels alongside the file status:

* Enables quick filtering of SEPs by status without opening files
* Provides immediate visibility of SEP states in PR lists
* Supports GitHub's search and filter capabilities
* Complements the canonical markdown status field
* Reduces friction for maintainers managing multiple SEPs

### Making This the Primary Process

Maintaining two overlapping canonical processes risked divergence and created confusion for contributors. Establishing the file-based approach as the primary method:

* Reduces cognitive overhead for new contributors
* Ensures consistency in the SEP corpus
* Simplifies maintenance for sponsors
* Aligns with industry best practices

## Backward Compatibility

* Existing issue-based SEPs remain valid and require no migration
* Historical GitHub Issue links continue to work
* Future SEPs should reference the new file locations in `seps/`
* Maintainers may optionally backfill historical SEPs into `seps/` for archival purposes

## Security Implications

No new security considerations beyond the standard code review process for pull requests.

## Reference Implementation

* This pull request (#1850) implements the canonical instructions in both `seps/README.md` and `docs/community/sep-guidelines.mdx`
* The process has been updated to reflect the PR-based workflow with status management via labels
* This SEP document itself serves as an example of the new format

# Vote

This SEP was accepted unanimously by the MCP Core Maintainers with a vote of 8 yes's, 0 no's and 0 absent votes on Friday December 28th, 2025 in a Discord poll.