# SEP-1865: MCP Apps - Interactive User Interfaces for MCP
Source: https://modelcontextprotocol.io/seps/1865-mcp-apps-interactive-user-interfaces-for-mcp

MCP Apps - Interactive User Interfaces for MCP

Final

Extensions Track

> [!NOTE]
>
> This SEP has reached Final status and is preserved as a historical record of
> the design as accepted. Changes made to the protocol after finalization are
> not reflected here. Refer to the [current
> specification](/specification/latest) and its changelog for authoritative
> requirements.

| Field | Value |
| - | - |
| **SEP** | 1865 |
| **Title** | MCP Apps - Interactive User Interfaces for MCP |
| **Status** | Final |
| **Type** | Extensions Track |
| **Created** | 2025-11-21 |
| **Author(s)** | Ido Salomon ([@idosal](https://github.com/idosal)), Liad Yosef ([@liadyosef](https://github.com/liadyosef)), Olivier Chafik ([@olivierchafik](https://github.com/olivierchafik)), Jerome Swannack ([@jeromeswannack](https://github.com/jeromeswannack)), Jonathan Hefner ([@jonathanhefner](https://github.com/jonathanhefner)), Anton Pidkuiko ([@antonpidkuiko](https://github.com/antonpidkuiko)), Nick Cooper ([@nickcooper](https://github.com/nickcooper)), Bryan Ashley ([@bryanashley](https://github.com/bryanashley)), Alexi Christakis ([@alexichristakis](https://github.com/alexichristakis)) |
| **Sponsor** | None (seeking sponsor) |
| **PR** | [#1865](https://github.com/modelcontextprotocol/modelcontextprotocol/pull/1865) |

***

## Abstract

This SEP proposes an extension to MCP (per SEP-1724) that enables servers to deliver interactive
user interfaces to hosts. MCP Apps introduces a standardized pattern for declaring UI resources via
the `ui://` URI scheme, associating them with tools through metadata, and facilitating
bi-directional communication between the UI and the host using MCP's JSON-RPC base protocol. This
extension addresses the growing community need for rich, interactive experiences in MCP-enabled
applications, maintaining security, auditability, and alignment with MCP's core architecture. The
initial specification focuses on HTML resources (`text/html;profile=mcp-app`) with a clear path for
future extensions.

## Motivation

MCP lacks a standardized way for servers to deliver rich, interactive user interfaces to hosts.
This gap blocks many use cases that require visual presentation and interactivity that go beyond
plain text or structured data. As more hosts adopt this capability, the risk of fragmentation and
interoperability challenges grows.

[MCP-UI](https://mcpui.dev/) has demonstrated the viability and value of MCP apps built on UI
resources and serves as a community playground for the UI spec and SDK. Fueled by a dedicated
community, it developed the bi-directional communication model and the HTML, external URL, and
remote DOM content types. MCP-UI's adopters, including hosts and providers such as Postman,
HuggingFace, Shopify, Goose, and ElevenLabs, have provided critical insights and contributions to
the community.

OpenAI's [Apps SDK](https://developers.openai.com/apps-sdk/), launched in November 2025, further
validated the demand for rich UI experiences within conversational AI interfaces. The Apps SDK
enables developers to build rich, interactive applications inside ChatGPT using MCP as its
backbone.

The architecture of both the Apps SDK and MCP-UI has significantly informed the design of this
specification.

However, without formal standardization:

* Servers cannot reliably expect UI support via MCP
* Each host may implement slightly different behaviors
* Security and auditability patterns are inconsistent
* Developers must maintain separate implementations or adapters for different hosts (e.g., MCP-UI
  vs. Apps SDK)

This SEP addresses the current limitations through an optional, backwards-compatible extension that
unifies the approaches pioneered by MCP-UI and the Apps SDK into a single, open standard.

## Specification

The full specification can be found at
[modelcontextprotocol/ext-apps](https://github.com/modelcontextprotocol/ext-apps/blob/main/specification/draft/apps.mdx).

At a high level, MCP Apps extends the Model Context Protocol to enable servers to deliver
interactive user interfaces to hosts. This extension introduces:

* **UI Resources:** Predeclared resources using the `ui://` URI scheme
* **Resource Discovery:** Tools reference UI resources via metadata
* **Bi-directional Communication:** UI iframes communicate with hosts using standard MCP JSON-RPC
  protocol
* **Security Model:** Mandatory iframe sandboxing with auditable communication

This specification focuses on HTML content (`text/html;profile=mcp-app`) as the initial content
type, with extensibility for future formats.

As an extension, MCP Apps is optional and must be explicitly negotiated between clients and servers
through the extension capabilities mechanism (see Capability Negotiation section in the
[full specification](https://github.com/modelcontextprotocol/ext-apps/blob/main/specification/draft/apps.mdx)).

## Rationale

### Predeclared resources vs. inline embedding

UI is modeled as predeclared resources (`ui://`), referenced by tools via metadata. This allows:

* Hosts to prefetch templates before tool execution, improving performance
* Separation of presentation (template) from data (tool results), facilitating caching
* Security review of UI resources

**Alternatives considered:**

* **Embedded resources:** Current MCP-UI approach, where resources are returned in tool results.
  Although it's more convenient for server development, it was deferred due to the gaps in
  performance optimization and the challenges in the UI review process.
* **Resource links:** Predeclare the resources but return links in tool results. Deferred due to
  the gaps in performance optimization.

### Reusing MCP JSON-RPC instead of a custom protocol

Reuses existing MCP infrastructure (type definitions, SDKs, etc.). JSON-RPC offers advanced
capabilities (timeouts, errors, etc.).

**Alternatives considered:**

* **Custom message protocol:** Current MCP-UI approach with message types like tool, intent,
  prompt, etc. These message types can be translated to a subset of the proposed JSON-RPC messages.
* **Global API object:** Rejected because it requires host-specific injection and doesn't work with
  external iframe sources. Syntactic sugar may still be added on the server/UI side.

### HTML-only MVP

* HTML is universally supported and well-understood
* Simplest security model (standard iframe sandbox)
* Allows screenshot/preview generation (e.g., via html2canvas)
* Sufficient for most observed use cases
* Provides a clear baseline for future extensions

**Alternatives considered:**

* **Include external URLs in MVP:** This is one of the easiest content types for servers to adopt,
  as it's possible to embed regular apps. However, it was deferred due to concerns around model
  visibility, inability to screenshot content, and review process. It may effectively be supported
  with the SEP's new `externalIframes` capability.

## Backward Compatibility

The proposal is an optional extension to the core protocol. Existing implementations continue
working without changes.

## Security Implications

Hosting interactive UI content from potentially untrusted MCP servers requires careful security
consideration.

Based on the threat model, MCP Apps proposes the following mitigations:

* **Iframe sandboxing**: All UI content runs in sandboxed iframes with restricted permissions
* **Predeclared templates**: Hosts can review HTML content before rendering
* **Auditable messages**: All UI-to-host communication goes through loggable JSON-RPC
* **User consent**: Hosts can require explicit approval for UI-initiated tool calls

A full threat model analysis and mitigations are available in the
[full specification](https://github.com/modelcontextprotocol/ext-apps/blob/main/specification/draft/apps.mdx).

## Reference Implementation

* [MCP-UI](https://github.com/idosal/mcp-ui) client and server SDKs support the patterns proposed
  in this spec.
* [ext-apps](https://github.com/modelcontextprotocol/ext-apps) repository contains a prototype
  implementation by Olivier Chafik.