# SEP-2085: Governance Succession and Amendment Procedures
Source: https://modelcontextprotocol.io/seps/2085-governance-succession-and-amendment

Governance Succession and Amendment Procedures

Final

Process

> [!NOTE]
>
> This SEP has reached Final status and is preserved as a historical record of
> the design as accepted. Changes made to the protocol after finalization are
> not reflected here. Refer to the [current
> specification](/specification/latest) and its changelog for authoritative
> requirements.

| Field | Value |
| - | - |
| **SEP** | 2085 |
| **Title** | Governance Succession and Amendment Procedures |
| **Status** | Final |
| **Type** | Process |
| **Created** | 2025-12-05 |
| **Author(s)** | David Soria Parra ([@dsp-ant](https://github.com/dsp-ant)) |
| **Sponsor** | David Soria Parra ([@dsp-ant](https://github.com/dsp-ant)) |
| **PR** | [#2085](https://github.com/modelcontextprotocol/modelcontextprotocol/pull/2085) |

***

## Abstract

This SEP establishes formal procedures for Lead Maintainer succession and governance amendment within the Model Context Protocol project. It defines clear processes for leadership transitions when a Lead Maintainer leaves their role and establishes requirements for proposing and approving changes to the governance structure itself.

## Motivation

The current MCP governance structure defines roles and responsibilities but lacks explicit procedures for two critical scenarios:

1. **Leadership Succession**: The governance document identifies Justin Spahr-Summers and David Soria Parra as Lead Maintainers (BDFLs) but does not specify what happens if one or both leave their roles. Without a defined succession process, an unexpected departure could create uncertainty about project leadership and decision-making authority.

2. **Governance Evolution**: As the MCP project grows and the community evolves, the governance structure may need to adapt. Currently, there is no defined process for how the governance document itself can be amended, which could lead to ad-hoc changes without proper community input or unclear authority for making such changes.

Establishing these procedures now, while the project leadership is stable, ensures continuity and provides clear guidance for future scenarios.

## Specification

The following sections shall be added to the MCP Governance document.

### Succession

If a Lead Maintainer leaves their role for any reason, the succession process begins upon their written notice or, if unable to provide notice, upon a determination by the remaining Lead Maintainer(s) or Core Maintainers that the Lead Maintainer is unable to continue serving.

If one or more Lead Maintainer(s) remain, they shall appoint a successor (by majority vote if multiple), and the remaining Lead Maintainer(s) will continue to govern until a successor is appointed.

If no Lead Maintainers remain, the Core Maintainers shall appoint a successor by majority vote within 30 days, and the project operates by two-thirds vote of Core Maintainers until a new Lead Maintainer is appointed.

### Amendment

Amendments to this governance structure may only be proposed by Lead Maintainers. Any proposed amendment must be approved by a two-thirds (2/3) majority of all Core Maintainers to take effect.

Amendment proposals shall:

1. Be submitted in writing with clear rationale for the proposed change
2. Include specific language describing the modification to existing governance provisions
3. Allow for a minimum comment period of five (5) days before voting
4. Be decided by recorded vote of Core Maintainers

## Rationale

### Succession Process Design

The succession process is designed with several principles in mind:

* **Continuity**: Remaining Lead Maintainers can continue operating and appoint successors without disruption to project governance.
* **Fallback Authority**: If all Lead Maintainers depart, Core Maintainers have clear authority to select new leadership, preventing a governance vacuum.
* **Time-Bound Process**: The 30-day requirement ensures succession happens promptly while allowing adequate time for deliberation.
* **Supermajority Interim Governance**: Two-thirds voting during interregnum periods ensures major decisions have broad support during transitional periods.

### Amendment Process Design

The amendment process balances stability with adaptability:

* **Lead Maintainer Proposal Authority**: Limiting proposal authority to Lead Maintainers prevents governance churn from frequent amendment proposals while ensuring those with deepest project investment can drive necessary changes.
* **Core Maintainer Approval**: Requiring two-thirds Core Maintainer approval ensures amendments have broad support from those actively governing the project.
* **Comment Period**: The five-day minimum comment period allows affected parties to review and provide input before voting.
* **Recorded Votes**: Transparency in voting ensures accountability and provides a historical record of governance decisions.

### Alternatives Considered

**Succession by Election**: An open election process was considered but rejected as potentially disruptive and slow during critical transition periods. The current proposal allows for quick succession while maintaining checks through the existing maintainer structure.

**Amendment by Any Maintainer**: Allowing any maintainer to propose amendments was considered but could lead to governance instability. The current approach balances stability with the ability to evolve.

**Longer Comment Periods**: Longer comment periods (e.g., 30 days) were considered but deemed excessive for a project that already has regular bi-weekly Core Maintainer meetings. Five days allows for at least one meeting cycle while enabling timely decisions.

## Backward Compatibility

This SEP adds new procedures without modifying existing governance structures. No backward compatibility concerns exist.

## Security Implications

This SEP has no direct security implications. However, clear succession procedures indirectly support security by ensuring continuous responsible stewardship of the project, including security-related decisions.

## Reference Implementation

Upon acceptance, this SEP will be implemented by adding the Succession and Amendment sections to `docs/community/governance.mdx`. The new sections will be inserted after the "Lead Maintainers (BDFL)" section and before the "Decision Process" section.

A draft pull request implementing these changes will be linked here once available.