# SEP-2106: Tools `inputSchema` & `outputSchema` Conform to JSON Schema 2020-12
Source: https://modelcontextprotocol.io/seps/2106-json-schema-2020-12

Tools `inputSchema` & `outputSchema` Conform to JSON Schema 2020-12

Final

Standards Track

> [!NOTE]
>
> This SEP has reached Final status and is preserved as a historical record of
> the design as accepted. Changes made to the protocol after finalization are
> not reflected here. Refer to the [current
> specification](/specification/latest) and its changelog for authoritative
> requirements.

| Field | Value |
| - | - |
| **SEP** | 2106 |
| **Title** | Tools `inputSchema` & `outputSchema` Conform to JSON Schema 2020-12 |
| **Status** | Final |
| **Type** | Standards Track |
| **Created** | 2026-01-06 |
| **Author(s)** | John McBride ([@jpmcb](https://github.com/jpmcb)) — original proposal; Ola Hungerford ([@olaservo](https://github.com/olaservo)) — current shepherd, post-SEP-1850 conversion |
| **Sponsor** | Ola Hungerford ([@olaservo](https://github.com/olaservo)) |
| **PR** | [#2106](https://github.com/modelcontextprotocol/modelcontextprotocol/pull/2106) |

***

## Abstract

This SEP proposes loosening the restrictions on `inputSchema`, `outputSchema`, and `structuredContent` to better support JSON Schema 2020-12. Specifically:

* **`inputSchema`**: Keeps `type: "object"` required (since tool arguments are objects), but allows any additional JSON Schema properties to support powerful validation compositions (`anyOf`, `oneOf`, `allOf`, etc.)
* **`outputSchema`**: Fully supports JSON Schema 2020-12 since MCP servers may return any valid JSON
* **`structuredContent`**: Accepts any JSON value validated by `outputSchema`

This proposal enables MCP servers to leverage the expressiveness of JSON Schema 2020-12 while maintaining backward compatibility with existing implementations.

## Motivation

The current MCP specification restricts tool schemas in ways that conflict with full JSON Schema support:

1. **inputSchema restriction**: Currently only allows `type`, `properties`, and `required` fields. This prevents use of composition keywords like `anyOf`, `oneOf`, and `allOf` for sophisticated object validation patterns.

2. **outputSchema restriction**: Also restricted to `type: "object"` with only `properties` and `required`, despite the specification claiming to support "JSON Schema."

3. **structuredContent restriction**: Defined as `{ [key: string]: unknown }` (an object with string keys), which prevents returning arrays—a common API response pattern.

### Real-World Impact

Consider a weather API tool that returns hourly forecasts:

```json theme={null}
[
  { "hour": "09:00", "temp": 68, "conditions": "sunny" },
  { "hour": "10:00", "temp": 72, "conditions": "partly cloudy" },
  { "hour": "11:00", "temp": 75, "conditions": "cloudy" }
]
```

Currently, this natural array response is **impossible** because `structuredContent` must be an object. Developers are forced to wrap arrays in unnecessary container objects:

```json theme={null}
{
  "forecasts": [
    { "hour": "09:00", "temp": 68, "conditions": "sunny" },
    ...
  ]
}
```

This artificial constraint:

* Adds unnecessary nesting to responses
* Conflicts with common REST API patterns
* Prevents direct schema validation of array responses

### Schema Composition Use Cases

The current `inputSchema` restriction prevents legitimate schema patterns. With this SEP, tools can use composition keywords alongside `type: "object"`:

```json theme={null}
{
  "type": "object",
  "oneOf": [
    { "properties": { "id": { "type": "string" } }, "required": ["id"] },
    { "properties": { "name": { "type": "string" } }, "required": ["name"] }
  ]
}
```

This pattern allows a tool to accept either an ID-based or name-based lookup—a common API design that is currently unsupported because the schema only allows `type`, `properties`, and `required` fields.

## Specification

### 1. Loosen inputSchema

**Current definition:**

```typescript theme={null}
inputSchema: {
  type: "object";
  properties?: { [key: string]: object };
  required?: string[];
};
```

**Proposed definition:**

```typescript theme={null}
inputSchema: {
  $schema?: string;
  type: "object";
  [key: string]: unknown;
};
```

The `inputSchema` field retains the `type: "object"` requirement (since tool arguments are always objects), but now accepts any additional JSON Schema properties. This enables:

* Composition keywords: `anyOf`, `oneOf`, `allOf`, `not`
* Conditional schemas: `if`/`then`/`else`
* Reference schemas: `$ref`, `$defs`
* Any other valid JSON Schema 2020-12 keywords

### 2. Loosen outputSchema

**Current definition:**

```typescript theme={null}
outputSchema?: {
  type: "object";
  properties?: { [key: string]: object };
  required?: string[];
};
```

**Proposed definition:**

```typescript theme={null}
outputSchema?: {
  $schema?: string;
  [key: string]: unknown;
};
```

The `outputSchema` field accepts any valid JSON Schema 2020-12 object, enabling schemas that validate arrays, primitives, or complex compositions. Unlike `inputSchema`, there is no `type: "object"` requirement since tool outputs can be any valid JSON.

### 3. Loosen structuredContent

**Current definition:**

```typescript theme={null}
structuredContent?: { [key: string]: unknown };
```

**Proposed definition:**

```typescript theme={null}
structuredContent?: unknown;
```

The `structuredContent` field accepts any valid JSON value that conforms to the tool's `outputSchema`. This includes:

* Objects: `{ "key": "value" }`
* Arrays: `[1, 2, 3]` or `[{ "id": "abc" }, { "id": "xyz" }]`
* Primitives: `"string"`, `42`, `true`, `null`

### 4. Documentation Updates

Update `docs/specification/draft/server/tools.mdx`:

* Remove statement that `structuredContent` is "returned as a JSON object"
* Clarify that `structuredContent` can be any JSON value conforming to `outputSchema`
* Add examples demonstrating array responses

### 5. Examples

#### Tool returning an array of objects:

```json theme={null}
{
  "name": "list_users",
  "description": "List all users in the system",
  "inputSchema": {
    "type": "object",
    "properties": {
      "limit": { "type": "integer", "minimum": 1, "maximum": 100 }
    }
  },
  "outputSchema": {
    "type": "array",
    "items": {
      "type": "object",
      "properties": {
        "id": { "type": "string" },
        "name": { "type": "string" },
        "email": { "type": "string", "format": "email" }
      },
      "required": ["id", "name"]
    }
  }
}
```

Response:

```json theme={null}
{
  "content": [
    {
      "type": "text",
      "text": "Found 2 users: Alice (u1, alice@example.com) and Bob (u2, bob@example.com)."
    }
  ],
  "structuredContent": [
    { "id": "u1", "name": "Alice", "email": "alice@example.com" },
    { "id": "u2", "name": "Bob", "email": "bob@example.com" }
  ]
}
```

#### Tool with composition schema:

```json theme={null}
{
  "name": "find_resource",
  "description": "Find a resource by ID or name",
  "inputSchema": {
    "type": "object",
    "oneOf": [
      {
        "properties": { "id": { "type": "string", "format": "uuid" } },
        "required": ["id"]
      },
      {
        "properties": { "name": { "type": "string", "minLength": 1 } },
        "required": ["name"]
      }
    ]
  }
}
```

## Rationale

### Why not just allow arrays?

While we could simply extend `structuredContent` to allow arrays, this would be an incomplete solution. The root cause is that the schema types are artificially restricted to `type: "object"`. By allowing any valid JSON Schema, we:

1. Enable the full power of JSON Schema 2020-12
2. Align with the specification's claim of JSON Schema support
3. Provide a consistent, principled approach rather than piecemeal fixes

### Why not require a wrapper object?

Requiring arrays to be wrapped in objects (e.g., `{ "items": [...] }`) was considered but rejected because:

1. It adds unnecessary complexity to responses
2. It conflicts with common API design patterns
3. It prevents direct schema validation of the actual response structure
4. JSON Schema already handles array validation elegantly

### Real-World API Patterns

Many production APIs return arrays directly:

* **GitHub Events API**: Returns arrays of event objects
* **AccuWeather Search API**: Returns arrays of location matches
* **REST collection endpoints**: Standard `GET /users` returns `[{...}, {...}]`

Forcing wrapper objects creates friction for developers integrating existing APIs with MCP. Generic JSON Schema validation libraries should work without MCP-specific customization.

### Alignment with JSON Schema 2020-12

JSON Schema 2020-12 provides powerful features for schema composition and validation. By removing artificial restrictions, MCP aligns with industry standards (OpenAPI 3.1 uses JSON Schema 2020-12) and enables developers to leverage existing JSON Schema knowledge and tooling.

### SDK Ecosystem Evidence

The friction caused by current restrictions is not theoretical. FastMCP, one of the most popular Python SDKs for MCP, has implemented extensive workarounds:

1. **Explicit error messages** acknowledge the limitation:

   ```python theme={null}
   raise ValueError(
       f"Output schemas must represent object types due to MCP spec limitations."
   )
   ```

2. **Auto-wrapping infrastructure** adds complexity:
   * A `_WrappedResult` dataclass wraps non-object returns
   * A custom `x-fastmcp-wrap-result` extension enables client-side unwrapping
   * Both SDK and client need matching wrap/unwrap logic

3. **Real bugs** have resulted from these workarounds:
   * Issue #2455: `$ref` schemas without `type: object` broke ALL tools on the server
   * Issue #2421: Unexpected `{"result": ...}` wrapping confused users

This demonstrates that the current restrictions create genuine ecosystem friction that SEP-2106 would eliminate.

### OpenAPI Precedent

The OpenAPI specification went through a similar evolution. OpenAPI 3.0 used an "extended subset" of JSON Schema with custom restrictions (like requiring `nullable: true` instead of allowing `"null"` as a type).

OpenAPI 3.1 made the strategic decision to fully align with JSON Schema 2020-12, accepting breaking changes to eliminate the friction. The result: better tooling compatibility and less ecosystem confusion.

| OpenAPI's Problem | MCP's Parallel |
| - | - |
| `type` must be string, not array | `inputSchema` only allows specific fields |
| Couldn't use standard null handling | Can't use `oneOf`/`anyOf` in schemas |
| Custom `nullable` keyword | Object-only `structuredContent` |
| Caused tooling confusion | Causes SDK workarounds |

MCP can learn from OpenAPI's experience rather than repeating the same evolution over several years.

## Backward Compatibility

This change is **wire-format backward compatible** but has nuances depending on the direction of the version mismatch.

### Compatibility Matrix

| | New client (post-SEP) | Old client (pre-SEP) |
| - | - | - |
| **New server (post-SEP)** | Fully compatible. | Compatible **only when the server returns object-typed `structuredContent`**. Arrays/primitives in `structuredContent` may break. |
| **Old server (pre-SEP)** | Fully compatible. Existing object-only schemas remain valid. | Unchanged. |

The asymmetry: a new server that takes advantage of array or primitive `structuredContent` (or composition keywords in `inputSchema`) cannot assume an old client will accept the response. Old clients written against the previous wire format may reject `structuredContent` that is not a JSON object, or fail to validate `inputSchema` containing keywords beyond `type`/`properties`/`required`.

To remain interoperable with older clients, **servers using array or primitive `structuredContent` MUST also emit a `TextContent` block containing the serialized JSON** (as already recommended in the tools specification). Clients that do not understand non-object `structuredContent` can fall back to the text content.

### TypeScript / SDK Migration

Widening the `structuredContent` field type from `{ [key: string]: unknown }` to `unknown` is a **source-breaking change for typed consumers**, even though the wire format is unchanged. Code such as:

```typescript theme={null}
const result = await client.callTool({ name: "get_weather", arguments: { ... } });
const temp = result.structuredContent?.temperature;        // previously compiled (type: unknown)
const city = result.structuredContent?.["city"] as string; // previously compiled
```

will no longer type-check after the change, because TypeScript forbids property access on `unknown` without a narrowing guard:

```typescript theme={null}
const sc = result.structuredContent;
if (sc && typeof sc === "object" && !Array.isArray(sc)) {
  const temp = (sc as Record<string, unknown>).temperature;
}
```

This break is intentional — the previous type was a lie whenever a tool returned a non-object — but SDK maintainers SHOULD:

* Document the migration in SDK release notes.
* Where ergonomic, provide typed helpers (e.g. generics over a tool's `outputSchema`) so consumers do not need to write narrowing guards by hand.

### Migration Path

* **Servers**: No migration is required to keep working as before. To use array or primitive `structuredContent`, also emit a serialized `TextContent` fallback.
* **Clients**: Old clients continue to work against object-only servers. To consume the new flexibility, accept any JSON value in `structuredContent` and validate against `outputSchema` if present.
* **SDKs**: Update generated types to mirror the new schema (`unknown` for `structuredContent`, open-ended `inputSchema`/`outputSchema`) and call out the source-breaking type change in release notes.

## Security Implications

JSON Schema validation already handles type checking, value constraints, and required field validation, and implementations MUST continue to validate all inputs and outputs against declared schemas. Allowing the full JSON Schema 2020-12 vocabulary surfaces two areas that warrant explicit guidance.

### `$ref` Dereferencing (SSRF and Fetch-DoS)

JSON Schema 2020-12 permits `$ref` to point at an absolute URI, not just a JSON Pointer into the same document. A naive implementation that resolves every `$ref` it encounters by issuing an HTTP request gives an attacker a server-side request forgery / fetch amplification primitive: a malicious tool definition can cause the host to fetch arbitrary URLs, including internal metadata endpoints or large payloads designed to exhaust resources.

To mitigate this:

* Implementations **MUST NOT** automatically dereference `$ref` values that resolve to a network URI (i.e. anything that is not a same-document JSON Pointer such as `#/$defs/Foo` or an internal `$anchor`).
* "Automatically" here means "as part of normal validation or schema processing, without explicit operator action." Implementations **MAY** offer an opt-in mode that fetches non-local `$ref`s, but it MUST be disabled by default and SHOULD enforce an allowlist of hosts (or at minimum reject loopback, link-local, and private network addresses), apply timeouts and size limits, and log dereferenced URIs.
* Schemas that fail to validate due to an unresolved external `$ref` SHOULD be rejected rather than silently treated as permissive.

### Composition-Keyword Resource Use

Composition keywords (`anyOf`, `oneOf`, `allOf`, `if`/`then`/`else`) and `$defs` enable expressive schemas, but pathological combinations can be expensive to validate. Implementations SHOULD apply reasonable bounds — for example, a maximum schema depth, a cap on the total number of subschemas, or a per-validation time budget — to prevent a malicious tool definition from acting as a CPU DoS vector against the validator.

## Reference Implementation

### TypeScript SDK

A reference implementation demonstrating the loosened type restrictions:

* **Branch**: [olaservo/typescript-sdk@sep-834-v1x](https://github.com/olaservo/typescript-sdk/tree/sep-834-v1x)
* **npm**: `@olaservo/mcp-sdk@1.25.2-sep834.4`
* **Key changes**:
  * `inputSchema`: Retains `type: "object"` but allows any additional JSON Schema properties (compositions like `oneOf`/`anyOf`)
  * `outputSchema`: Any valid JSON Schema object (arrays, primitives, objects, compositions)
  * `structuredContent`: Any JSON value (objects, arrays, or primitives)
  * McpServer high-level API updated to support array and primitive outputSchema

### Everything Server Demo Tools

Three demo tools added to the `everything` server demonstrating SEP-2106 capabilities:

* **Branch**: [olaservo/servers@sep-834-json-schema-2020-12](https://github.com/olaservo/servers/tree/sep-834-json-schema-2020-12/src/everything)
* **npm**: `@olaservo/mcp-server-everything-sep834@1.1.0-sep834.1`
* **Tools**:
  * `get-weather-forecast`: Returns **raw array** of hourly forecasts directly in `structuredContent`
    * Matches the exact example from SEP-2106's Motivation section
    * `outputSchema`: `z.array(HourlyForecastSchema)` - array type at root
    * `structuredContent`: `[{hour, temp, conditions}, ...]` - direct array
  * `find-by-id-or-name`: Demonstrates flexible input patterns (accepts `id` OR `name`)
  * `get-count`: Returns **raw number** directly in `structuredContent` (not wrapped in object)
    * `outputSchema`: `z.number()` - primitive type at root
    * `structuredContent`: `42` - direct primitive

### Related Links

* Original PR: [https://github.com/modelcontextprotocol/modelcontextprotocol/pull/881](https://github.com/modelcontextprotocol/modelcontextprotocol/pull/881)
* Related issue: [https://github.com/modelcontextprotocol/modelcontextprotocol/issues/834](https://github.com/modelcontextprotocol/modelcontextprotocol/issues/834)
* `outputSchema` type restriction inconsistency: [https://github.com/modelcontextprotocol/modelcontextprotocol/issues/1906](https://github.com/modelcontextprotocol/modelcontextprotocol/issues/1906)
* TypeScript SDK schema types: [https://github.com/modelcontextprotocol/typescript-sdk/issues/1149](https://github.com/modelcontextprotocol/typescript-sdk/issues/1149)
* SEP-2200 (Clarify Tool Result Content and Model Visibility): [https://github.com/modelcontextprotocol/modelcontextprotocol/pull/2200](https://github.com/modelcontextprotocol/modelcontextprotocol/pull/2200)

### Implementation Guidance

SDK implementations will need to:

1. Update `inputSchema` types to retain `type: "object"` but allow any additional JSON Schema properties
2. Update `outputSchema` types to allow any valid JSON Schema (remove `type: "object"` constraint)
3. Update `structuredContent` types to accept any valid JSON value
4. Update JSON Schema definitions accordingly

## Acknowledgments

This proposal builds on discussions in GitHub issue #834 and incorporates feedback from the MCP community.