# SEP-2127: MCP Server Cards - HTTP Server Discovery
Source: https://modelcontextprotocol.io/seps/2127-mcp-server-cards

MCP Server Cards - HTTP Server Discovery

Final

Extensions Track

> [!NOTE]
>
> This SEP has reached Final status and is preserved as a historical record of
> the design as accepted. Changes made to the protocol after finalization are
> not reflected here. Refer to the [current
> specification](/specification/latest) and its changelog for authoritative
> requirements.

| Field | Value |
| - | - |
| **SEP** | 2127 |
| **Title** | MCP Server Cards - HTTP Server Discovery |
| **Status** | Final |
| **Type** | Extensions Track |
| **Created** | 2026-01-21 |
| **Author(s)** | David Soria Parra ([@dsp-ant](https://github.com/dsp-ant)), Sam Morrow ([@SamMorrowDrums](https://github.com/SamMorrowDrums)), Tadas Antanavicius ([@tadasant](https://github.com/tadasant)); on behalf of the Server Card Working Group |
| **Sponsor** | David Soria Parra ([@dsp-ant](https://github.com/dsp-ant)) |
| **PR** | [#2127](https://github.com/modelcontextprotocol/modelcontextprotocol/pull/2127) |

***

## Abstract

This SEP proposes adding a standardized, self-contained format to describe MCP servers for pre-connection discovery. This enables clients to automatically discover available transports, protocol versions, and connection guidance before establishing a connection.

As an Extensions Track SEP (per [SEP-2133](./2133-extensions.md)), this document charters the **Server Card** extension and names its Working Group and maintainers. The detailed, normative wire format — the Server Card schema, field definitions, the discovery mechanics, and the full security analysis — is maintained in the [experimental-ext-server-card](https://github.com/modelcontextprotocol/experimental-ext-server-card) repository rather than inline here, following the precedent set by [SEP-1865 (MCP Apps)](./1865-mcp-apps-interactive-user-interfaces-for-mcp.md).

## Motivation

MCP clients need an out-of-band way to discover remote servers before choosing or opening a transport. Runtime mechanisms such as `server/discover` become available only after a client already knows where to connect. This creates friction for discovery, integration, and optimization scenarios.

### Current Pain Points

* **Manual Endpoint Configuration**: Users must manually configure transport URLs for each server, with no standardized discovery mechanism.
* **No Domain-Level Discovery**: Clients cannot automatically discover available MCP servers on a domain. This prevents automated integration scenarios, such as registry crawling or service auto-detection.
* **No Out-of-Band Metadata**: Runtime discovery still requires a configured transport and a live connection, so it cannot support domain crawling, indexing, or pre-connection configuration.

### Proposed Solution

This SEP introduces **MCP Server Cards** – structured metadata documents that servers expose through standardized mechanisms. For domain-level discovery, an AI Catalog can link to or embed the relevant Server Cards. Cards themselves can be hosted at any unreserved URI, with `<streamable-http-url>/server-card` reserved as the recommended location. These documents provide static server information without requiring connection establishment.

### Enabled Use Cases

* **Autoconfiguration**: IDE extensions can automatically configure themselves when pointed at a domain, eliminating manual setup.
* **Automated Discovery**: Clients and registries can crawl domains to discover available MCP servers, enabling ecosystem-wide server indexes.
* **Reduced Latency:** Display server information and metadata without opening each advertised endpoint.

### Relationship to `server/discover`

Server Cards provide out-of-band, HTTP-oriented discovery: public, cacheable, and indexable metadata that can tell a client where to connect. The [`server/discover`](https://modelcontextprotocol.io/specification/draft/server/discover) RPC provides live, in-protocol discovery consistently across transports once an endpoint is known and reachable. The mechanisms overlap in identity, endpoint, and protocol-version metadata and SHOULD remain aligned. If they disagree, clients SHOULD prefer the live `server/discover` values.

### Discovery

#### Relationship to AI Catalog

The [AI Catalog](https://github.com/Agent-Card/ai-catalog) provides a decentralized, protocol-agnostic mechanism for identifying AI artifacts. An AI Catalog entry can link to or embed an MCP Server Card, leaving the catalog responsible for domain-level discovery and the Server Card responsible for MCP-specific identity and connection details.

#### MCP Connection Details

MCP Server Cards provide a richer, MCP-specific definition that can be used by MCP clients to actually connect and start performing MCP operations. The canonical discovery path and the relationship to the broader [AI Catalog](https://github.com/Agent-Card/ai-catalog) are specified in the extension repository's [`docs/discovery.md`](https://github.com/modelcontextprotocol/experimental-ext-server-card/blob/main/docs/discovery.md).

Example:

* "Restaurant A" works with platform "Restaurant Reservations SaaS" to provide MCP-powered bookings for their restaurant
* Restaurant A also works with platform "Jobs SaaS" to provide MCP-powered job listings to prospective job seekers
* Restaurant A would advertise the two relevant Server Cards in an AI Catalog at `restaurant-a.com/.well-known/ai-catalog.json`
* Restaurant Reservations SaaS would expose a Server Card per restaurant it hosts (one for Restaurant A, one for Restaurant B, etc.)
* Jobs SaaS would expose a Server Card per entity it hosts (one for Restaurant A, one for Coffee Shop B, etc.)

We can develop and iterate on MCP Server Cards independently from AI Catalog, as long as catalog entries can identify Server Cards hosted and maintained elsewhere.

### Relationship to the MCP Registry's `server.json`

MCP Server Cards describe *remote* MCP connectivity only. The MCP Registry's [`server.json`](https://github.com/modelcontextprotocol/registry/blob/main/docs/reference/server-json/generic-server-json.md) separately describes registry entries, including locally installable packages and their runtime configuration. The Registry owns that schema; the Server Card extension does not define a `Server` superset or package-installation types.

Where the formats cover the same concepts, such as identity, documentation, and remote endpoints, they use compatible metadata where practical. A Registry entry can reference or embed a card's remote information, while vendors that need to attach installation hints directly to a card can use namespaced `_meta`.

## Specification

The full specification is maintained in the
[experimental-ext-server-card](https://github.com/modelcontextprotocol/experimental-ext-server-card)
repository. The TypeScript file [`schema.ts`](https://github.com/modelcontextprotocol/experimental-ext-server-card/blob/main/schema.ts)
is the single source of truth; the generated [`schema.json`](https://github.com/modelcontextprotocol/experimental-ext-server-card/blob/main/schema.json)
and the discovery mechanics in [`docs/discovery.md`](https://github.com/modelcontextprotocol/experimental-ext-server-card/blob/main/docs/discovery.md)
are derived from it.

For purposes of SEP review, [extension repository snapshot `526201bb`](https://github.com/modelcontextprotocol/experimental-ext-server-card/tree/526201bbc80231daa40ffcdecfc9da4e54e5dc93) captures the contract considered by this proposal. After acceptance, implementers should follow the current, versioned extension specification rather than this historical snapshot. As defined by [SEP-2133](./2133-extensions.md#iteration), extension maintainers may evolve the specification independently while preserving backward compatibility; breaking changes require a new extension identifier.

At a high level, the Server Card extension introduces:

* **Server Card document**: A static metadata document describing a *remote* MCP server — its identity (`name`, `version`, `description`, optional `title` / `icons` / `repository` / `websiteUrl`), its remote transport endpoints (URLs, headers, variable templates, supported protocol versions), and optional namespaced `_meta` data. `_meta` is not used to advertise MCP capabilities or negotiated extension support. The precise field set is defined in the extension repository's [`schema.ts`](https://github.com/modelcontextprotocol/experimental-ext-server-card/blob/main/schema.ts).
* **Discovery**: An AI Catalog can link to or embed multiple cards. Cards can be hosted at any unreserved URI, with `<streamable-http-url>/server-card` reserved as the recommended location. The media types, catalog format, and browser-oriented CORS and caching guidance are specified in [`docs/discovery.md`](https://github.com/modelcontextprotocol/experimental-ext-server-card/blob/main/docs/discovery.md).

As an extension, MCP Server Cards are **optional** and additive: servers that do not publish a card continue to work normally through standard MCP connections and runtime discovery (see [Backward Compatibility](#backward-compatibility)).

## Rationale

### Why Use `.well-known` for AI Catalog?

For automated domain-level discovery, an AI Catalog can be published at `/.well-known/ai-catalog.json`. The `.well-known` URI pattern is an established IETF standard (RFC 8615) used by many protocols for service discovery, including OAuth 2.0 Authorization Server Metadata (RFC 8414). This approach:

* Provides a predictable, standardized location for discovery
* Requires no prior knowledge of server configuration
* Works with standard HTTP infrastructure (caches, CDNs, load balancers)
* Is already familiar to developers working with web services

### Why Align with Registry Metadata?

MCP Server Cards aim to provide a static representation of server identity and connection details so that clients can discover and connect to them without prior knowledge of their existence.

The MCP Registry and Server Cards serve different consumers but share concepts such as server identity and remote endpoints. Reusing compatible field names where those concepts overlap reduces needless translation while allowing each owner to evolve its schema independently.

### Why Exclude Primitives?

This specification intentionally omits primitive definitions (tools, resources, and prompts) from server cards. MCP servers are inherently dynamic: the primitives a server exposes can vary by authenticated user, session, configuration, feature flags, deployment state, and more. A static document cannot reliably represent this surface, and there is currently no viable substitute for runtime listing via the protocol's standard operations (`tools/list`, `resources/list`, `prompts/list`) with the logged-in user's identity. Including primitives prematurely risks disadvantaging dynamic servers and encouraging clients to rely on information that may be incorrect. A follow-on SEP should address the prerequisites, such as variant enumeration and clear consumer contracts, before primitive advertisement is added.

For the same reason, the initial Server Card format does not advertise MCP capabilities or extension support. `supportedProtocolVersions` lets a client determine whether it can attempt a connection; capabilities and extensions describe negotiated runtime behavior and can depend on the client, identity, configuration, and deployment state. They remain available through live protocol negotiation. Namespaced `_meta` is for non-standard metadata and is not a substitute for standardized capability or extension fields. A future revision can add those fields once it defines how static claims relate to runtime variants.

### Why Not Wait for Primitives?

The debate around primitives should not delay server card adoption. Discovery (knowing that a server exists, where to connect, and what transports and protocol versions it supports) is enormously valuable on its own. It is the information an end user or IDE needs to install and configure a server, and it is the information a registry needs to index one. None of this depends on knowing the server's tool list in advance.

Server cards without primitives already enable the core use cases that motivate this SEP: autoconfiguration, domain-level discovery, reduced-latency metadata retrieval, and registry integration. Primitives can be added in a future revision once the ecosystem has the right mechanisms to advertise them safely. Shipping discovery now, and shipping it correctly, is more important than shipping a larger surface that risks being wrong.

### Other Considered Discovery Mechanisms

**DNS-based discovery**: We considered using DNS TXT records for discovery, similar to DKIM or SPF. However, this approach would be limited to domain-level discovery and wouldn't work for path-based or port-based MCP servers, making it too restrictive.

**Header-based discovery**: We considered using HTTP headers (similar to Link headers) to advertise server card locations. While this could work, it requires an HTTP request to the main endpoint first, eliminating many of the benefits of pre-connection discovery.

## Backward Compatibility

This SEP is fully backward compatible with existing MCP implementations:

* Server cards are **optional**. Servers that don't implement them continue to work normally through standard MCP connections and runtime discovery.
* Clients that don't support server cards can ignore them and connect using configured endpoints.
* No changes to core MCP protocol messages or connection flows are required.

### Migration Path

1. **Phase 1** (Optional): Servers can begin exposing server cards without requiring client support
2. **Phase 2** (Recommended): Clients can implement server card fetching for enhanced discovery and pre-connection validation
3. **Phase 3** (Future): The ecosystem can develop tooling around server cards for registries, security scanning, and automated discovery

## Security Implications

Server Cards are publicly accessible, read-only metadata documents served over HTTP, and the extension's security posture follows from that:

* **Information disclosure**: Cards are public by design; servers MUST NOT include credentials, internal network topology, proprietary logic, or user/session-specific data.
* **Primitive exclusion as a safety property**: Cards deliberately exclude primitive definitions (tools, resources, prompts) so clients cannot trust a static manifest for access-control or safety decisions; primitives are always validated at runtime via standard list operations.
* **CORS**: Wide-open CORS (`Access-Control-Allow-Origin: *`) is acceptable because cards carry only public, read-only metadata.
* **Transport security and MITM**: Cards SHOULD be served over HTTPS with certificate validation; because cards are advisory and clients verify their claims against live runtime metadata, a compromised card primarily affects discoverability rather than security.
* **Denial of service**: Servers SHOULD rate-limit discovery endpoints and clients SHOULD respect cache headers.

The full threat model and the normative CORS/caching/transport requirements are maintained in the extension repository's [`docs/discovery.md`](https://github.com/modelcontextprotocol/experimental-ext-server-card/blob/main/docs/discovery.md).

## Reference Implementation

The Server Card extension is incubated in the
[experimental-ext-server-card](https://github.com/modelcontextprotocol/experimental-ext-server-card)
repository, which holds the TypeScript schema source of truth, the generated JSON Schema,
discovery documentation, and valid/invalid example documents exercised by a validation script.

[python-sdk#2951](https://github.com/modelcontextprotocol/python-sdk/pull/2951) is an experimental
Server Cards implementation for the Python SDK by @dsp-ant: server-side card construction and
serving, client-side fetch and validation, and Pydantic models for the `ServerCard` shape, with tests
that round-trip the conformance examples.

[go-sdk#1024](https://github.com/modelcontextprotocol/go-sdk/pull/1024) provides an experimental
Go SDK server-side reference implementation for constructing and serving Server Cards.

[tadasant/goose#1](https://github.com/tadasant/goose/pull/1) demonstrates Server Card discovery and
installation in the Goose CLI and Desktop client.

## Working Group and Maintainers

* **Working Group**: Server Card Working Group (see the [Server Card WG discussion #2563](https://github.com/modelcontextprotocol/modelcontextprotocol/discussions/2563)).
* **Extension Maintainers**: David Soria Parra (@dsp-ant), Sam Morrow (@SamMorrowDrums), Tadas Antanavicius (@tadasant).
* **Extension repository**: [modelcontextprotocol/experimental-ext-server-card](https://github.com/modelcontextprotocol/experimental-ext-server-card) (graduating to `ext-server-card` on acceptance).

## References

* [SEP-1865: MCP Apps (Extensions Track precedent)](./1865-mcp-apps-interactive-user-interfaces-for-mcp.md)
* [SEP-2133: Extensions](./2133-extensions.md)
* [RFC 8414: OAuth 2.0 Authorization Server Metadata](https://datatracker.ietf.org/doc/html/rfc8414)
* [RFC 8615: Well-Known URIs](https://datatracker.ietf.org/doc/html/rfc8615)
* [MCP Protocol Specification](https://modelcontextprotocol.io/specification)
* [Original GitHub Issue #1649](https://github.com/modelcontextprotocol/modelcontextprotocol/issues/1649)