# SEP-2133: Extensions
Source: https://modelcontextprotocol.io/seps/2133-extensions

Extensions

Final

Standards Track

> [!NOTE]
>
> This SEP has reached Final status and is preserved as a historical record of
> the design as accepted. Changes made to the protocol after finalization are
> not reflected here. Refer to the [current
> specification](/specification/latest) and its changelog for authoritative
> requirements.

| Field | Value |
| - | - |
| **SEP** | 2133 |
| **Title** | Extensions |
| **Status** | Final |
| **Type** | Standards Track |
| **Created** | 2025-01-21 |
| **Author(s)** | Peter Alexander ([@pja-ant](https://github.com/pja-ant)) |
| **Sponsor** | None (seeking sponsor) |
| **PR** | [#2133](https://github.com/modelcontextprotocol/modelcontextprotocol/pull/2133) |

***

## Abstract

This SEP establishes a lightweight framework for extending the Model Context Protocol through optional, composable extensions. This proposal defines a governance model and presentation structure for extensions that allows the MCP ecosystem to evolve while maintaining core protocol stability. Extensions enable experimentation with new capabilities without forcing adoption across all implementations, providing clear extension points for the community to propose, review, and adopt enhanced functionality.

This SEP defines both official extensions (maintained by MCP maintainers) and experimental extensions (an incubation pathway for Working Groups and Interest Groups to prototype and collaborate on extension ideas before formal acceptance). Externally maintained extensions will likely come at a later stage.

## Motivation

MCP currently lacks any form of guidance on how extensions are to be proposed or adopted. Without a process, it is unclear how these extensions are governed, what expectations there are around implementation, how they should be referenced in the specification, etc.

## Specification

### Definition

An MCP extension is an optional addition to the specification that defines capabilities beyond the core protocol. Extensions enable functionality that may be modular (e.g., distinct features like authentication), specialized (e.g., industry-specific logic), or experimental (e.g., features being incubated for potential core inclusion).

Extensions are identified using a unique *extension identifier* with the format: `{vendor-prefix}/{extension-name}`, e.g. `io.modelcontextprotocol/oauth-client-credentials` or `com.example/websocket-transport`. The names follow the same rules as the [\_meta keys](https://modelcontextprotocol.io/specification/draft/basic/index#_meta), except that the prefix is mandatory.

To prevent identifier collisions, the vendor prefix SHOULD be a reversed domain name that the extension author owns or controls (similar to Java package naming conventions). For example, a company owning `example.com` would use `com.example/` as their prefix.

Breaking changes MUST use a new identifier, e.g. `io.modelcontextprotocol/oauth-client-credentials-v2`. A breaking change is any modification that would cause existing compliant implementations to fail or behave incorrectly, including: removing or renaming fields, changing field types, altering the semantics of existing behavior, or adding new required fields.

Extensions may have settings that are sent in client/server messages for fine-grained configuration.

This SEP defines *Official Extensions* and *Experimental Extensions*. Experimental extensions are maintained within the MCP organization as an incubation pathway but are not yet officially accepted. *Unofficial extensions* are not recognized by MCP governance and may be introduced and governed by developers outside the MCP organization.

### Official Extensions

Official extensions live inside the MCP github org at [https://github.com/modelcontextprotocol/](https://github.com/modelcontextprotocol/) and are officially developed and recommended by MCP maintainers. Official extensions use the `io.modelcontextprotocol` vendor prefix in their extension identifiers.

An *extension repository* is a repository within the official modelcontextprotocol github org with the `ext-` prefix, e.g. [https://github.com/modelcontextprotocol/ext-auth](https://github.com/modelcontextprotocol/ext-auth).

* Extension repositories are created at the core maintainers discretion with the purpose of grouping extensions in a specific area (e.g. auth, transport, financial services).
* A repository has a set of maintainers (identified by MAINTAINERS.md) appointed by the core maintainers that are responsible for the repository and extensions within it (e.g. [ext-auth MAINTAINERS.md](https://github.com/modelcontextprotocol/ext-auth/blob/main/MAINTAINERS.md), [ext-apps MAINTAINERS.md](https://github.com/modelcontextprotocol/ext-apps/blob/main/MAINTAINERS.md)).
* Extensions SHOULD have an associated working group or interest group to guide their development and gather community input.

An *extension* is a versioned specification document within an extension repository, e.g. [https://github.com/modelcontextprotocol/ext-auth/blob/main/specification/stable/oauth-client-credentials/2026-07-28/oauth-client-credentials.mdx](https://github.com/modelcontextprotocol/ext-auth/blob/main/specification/stable/oauth-client-credentials/2026-07-28/oauth-client-credentials.mdx)

* Extension specifications MUST use the same language as the core specification (i.e. \[[BCP 14](https://www.rfc-editor.org/info/bcp14)] \[[RFC2119](https://datatracker.ietf.org/doc/html/rfc2119)] \[[RFC8174](https://datatracker.ietf.org/doc/html/rfc8174)]) and SHOULD be worded as if they were part of the core specification.

While day-to-day governance is delegated to extension repository maintainers, the core maintainers retain ultimate authority over official extensions, including the ability to modify, deprecate, or remove any extension.

### Experimental Extensions

Experimental extensions provide an incubation pathway for Working Groups (WGs) and Interest Groups (IGs) to facilitate discovery, prototype ideas, and collaborate on extension concepts before formal SEP submission. Experimental extensions allow cross-company collaboration under neutral governance with clear anti-trust protection and IP clarity.

An *experimental extension repository* is a repository within the official modelcontextprotocol github org with the `experimental-ext-` prefix, e.g. `https://github.com/modelcontextprotocol/experimental-ext-interceptors`.

* Any maintainer MAY create an experimental extension repository while the associated SEP is still in draft state (or before a SEP has been submitted).
* Experimental extensions MUST be associated with a Working Group or Interest Group, whose maintainers are responsible for day-to-day governance of the repository.
* Experimental extension repositories MUST clearly indicate their experimental/non-official status (e.g., in the README) to avoid confusion with official extensions.
* Any published packages from experimental extensions MUST use naming that clearly indicates their experimental status.
* Core maintainers retain oversight of experimental extension repositories, including the ability to archive or remove them.

To graduate an experimental extension to official status, the standard SEP process (Extensions Track) applies. The experimental repository and any reference implementations developed during incubation MAY be referenced in the SEP to demonstrate the extension's practicality.

### Lifecycle

#### Creation

Extensions MAY optionally begin as experimental extensions (see *Experimental Extensions* section) to facilitate prototyping and collaboration before formal submission. This incubation period is encouraged but not required.

To become an official extension, extensions are created via a SEP in the [main MCP repository](https://github.com/modelcontextprotocol/modelcontextprotocol/) using the [standard SEP guidelines](https://modelcontextprotocol.io/community/sep-guidelines) but with a new type: **Extensions Track**. This type follows the same review and acceptance process as Standards Track SEPs, but clearly indicates that the proposal is for an extension rather than a core protocol addition. The SEP must identify the Working Group and Extension Maintainers that will be responsible for the extension. See [SEP-2148](https://github.com/modelcontextprotocol/modelcontextprotocol/pull/2148) for how maintainers are appointed.

Extension SEPs:

* SHOULD be discussed and iterated on in a relevant working group prior to submission.
* MUST have at least one reference implementation in an official SDK prior to review to ensure the extension is practical and implementable.
* MAY reference an existing experimental extension repository and implementations developed during incubation.
* Will be reviewed by the Core Maintainers, who have the final authority over its inclusion as an Official Extension.

Once approved, the author SHOULD produce a PR that introduces the extension to the extension repository and reference in the main spec (see *Spec Recommendation* section). Approved extensions MAY be implemented in additional clients / servers / SDKs (see *SDK Implementation*).

#### Iteration

Once accepted, extensions may be iterated on without further review from the Core Maintainers. The extension repository maintainers are responsible for the review and acceptance of changes to an extension and SHOULD coordinate change via the relevant working group(s). As extensions are independent of the core protocol, extensions may be updated and deployed at any time, but changes MUST ensure they account for backwards compatibility in their design.

#### Promotion to Core Protocol (Optional)

Eventually, some extensions MAY transition to being core protocol features. This SHOULD be treated as a Standards Track SEP with separate core maintainer review. Note that not all extensions are suitable for inclusion in the core protocol (e.g. those specific to an industry) and may remain as extensions indefinitely.

### Spec Recommendation

Extensions will be referenced from a new page on the MCP website at [modelcontextprotocol.io/extensions](http://modelcontextprotocol.io/extensions) (to be created) with links to their specification.

Links to relevant extensions MAY also be added to the core specification as appropriate (e.g. [https://modelcontextprotocol.io/specification/draft/basic/authorization](https://modelcontextprotocol.io/specification/draft/basic/authorization) may link to ext-auth extensions), but they MUST be clearly advertised as optional extensions and SHOULD be links only (not copies of specification text).

### SDK Implementation

SDKs MAY implement extensions. Where implemented, extensions MUST be disabled by default and require explicit opt-in. SDK documentation SHOULD list supported extensions.

SDK maintainers have full autonomy over extension support in their SDKs:

* Maintainers are solely responsible for the implementation and maintenance of any extensions they choose to support.
* Maintainers are under no obligation to implement any extension or accept contributed implementations. Extension support is not required for 100% protocol conformance or the upcoming SDK conformance tiers.
* This SEP does not prescribe how SDKs should structure or package extensions. Maintainers may provide extension points, plugin systems, or any other mechanism they see fit.

### Evolution

All extensions evolve **independently** of the core protocol, i.e. a new version of an extension MAY be published without review by the core maintainers. Minor updates, bug fixes, and non-breaking enhancements to an extension do not require a new SEP; these changes are managed by the extension repository maintainers.

Extensions SHOULD be versioned, but exact versioning approach is not specified here.

### Negotiation

Clients and servers advertise their support for extensions in the [ClientCapabilities](https://modelcontextprotocol.io/specification/2025-06-18/schema#clientcapabilities) and [ServerCapabilities](https://modelcontextprotocol.io/specification/2025-06-18/schema#servercapabilities) fields respectively, and in the [Server Card](https://github.com/modelcontextprotocol/modelcontextprotocol/issues/1649) (currently in progress).

A new "extensions" field will be introduced to each that is a map of *extension identifiers* to per-extension settings objects. Each extension specifies the schema of its settings object; an empty object indicates no settings.

#### Client Capabilities

Clients advertise extension support in the `initialize` request:

```json theme={null}
{
  "jsonrpc": "2.0",
  "id": 1,
  "method": "initialize",
  "params": {
    "protocolVersion": "2025-06-18",
    "capabilities": {
      "roots": {
        "listChanged": true
      },
      "extensions": {
        "io.modelcontextprotocol/ui": {
          "mimeTypes": ["text/html;profile=mcp-app"]
        }
      }
    },
    "clientInfo": {
      "name": "ExampleClient",
      "version": "1.0.0"
    }
  }
}
```

#### Server Capabilities

Servers advertise extension support in the `initialize` response:

```json theme={null}
{
  "jsonrpc": "2.0",
  "id": 1,
  "result": {
    "protocolVersion": "2025-06-18",
    "capabilities": {
      "tools": {},
      "extensions": {
        "io.modelcontextprotocol/ui": {}
      }
    },
    "serverInfo": {
      "name": "ExampleServer",
      "version": "1.0.0"
    }
  }
}
```

#### Server-Side Capability Checking

Servers SHOULD check client capabilities before offering extension-specific features:

```typescript theme={null}
const hasUISupport = clientCapabilities?.extensions?.[
  "io.modelcontextprotocol/ui"
]?.mimeTypes?.includes("text/html;profile=mcp-app");

if (hasUISupport) {
  // Register tools with UI features
} else {
  // Register text-only fallback
}
```

#### Graceful Degradation

If one party supports an extension but the other does not, the supporting party MUST either revert to core protocol behavior or reject the request with an appropriate error if the extension is mandatory. Extensions SHOULD document their expected fallback behavior. For example, a server offering UI-enhanced tools should still return meaningful text content for clients that do not support the UI extension, while a server requiring a specific authentication extension MAY reject connections from clients that do not support it.

### Legal Requirements

#### Trademark Policy

* Use of MCP trademarks in extension identifiers does not grant trademark rights. Third parties may not use 'MCP', 'Model Context Protocol', or confusingly similar marks in ways that imply endorsement or affiliation.
* MCP makes no judgment about trademark validity of terms used in extensions.

#### Antitrust

* Extension developers acknowledge that they may compete with other participants, have no obligation to implement any extension, are free to develop competing extensions and protocols, and may license their technology to third parties including for competing solutions.
* Status as an official extension does not create an exclusive relationship.
* Extension repository maintainers act in individual capacity using best technical judgment.

#### Licensing

Official extensions MUST be available under the Apache 2.0 license.

#### Contributor License Grant

By submitting a contribution to an official MCP extension repository, you represent that:

1. You have the legal authority to grant the rights in this agreement
2. Your contribution is your original work, or you have sufficient rights to submit it
3. You grant to Linux Foundation and recipients of the specification a perpetual, worldwide, non-exclusive, no-charge, royalty-free, irrevocable license to:
   * Reproduce, prepare derivative works of, publicly display, publicly perform, sublicense, and distribute the contribution
   * Make, have made, use, offer to sell, sell, import, and otherwise transfer implementations

#### No Other Rights

Except as explicitly set forth in this section, no other patent, trademark, copyright, or other intellectual property rights are granted under this agreement, including by implication, waiver, or estoppel.

### Not Specified

This SEP does not specify all aspects of an extension system. The following is an incomplete list of what this SEP does not address:

* **Schema**: we do not specify a mechanism for extensions to advertise how they modify the schema.
* **Dependencies**: we do not specify if/how extensions may have dependencies on specific core protocol versions, or interdependencies with other extensions (or versions of extensions).
* **Profiles**: we do not specify a way of grouping extensions.

These are omitted not because they are unimportant, but because they may be added later and the goal of this SEP is simply to get some initial extension structure off the ground and defers detailed technical discussion around more complex/debatable aspects of extensions.

## Rationale

This design for extensions uses the following principles:

* **Start simple**: the intention is to have a relatively simple mechanism that allows people to start building and proposing extensions in a structured way.
* **Clear governance**: For now, the focus is on clear governance and less on implementation details.
* **Refine later**: Over time, once we have more experience with extensions, we can adjust the approach appropriately.

Some specific design choices:

* **Why extension repositories instead of individual/independent extensions?** Repositories provide a natural group and governance structure that allows for the repository maintainers to enforce structure and conformity to extensions. It avoids a failure case of different extensions in an area working in incompatible ways. Also provides a way to delegate much of the governance work.
* **Why not require core maintainer review for official extensions?** Delegated reviews allows for extensions to evolve autonomously without being bottlenecked on core maintainer review, which is already a (often months) long process.
* **Why separate versioning?** Extensions are additions to the spec and optional so there is no need to tie versions together. Separate versions allow for more rapid iteration.

## Backward Compatibility

The extension framework itself is purely additive to the core protocol, so there are no backwards compatibility concerns with the core specification.

The design described in this SEP is consistent with existing official extensions ([ext-apps](https://github.com/modelcontextprotocol/ext-apps) and [ext-auth](https://github.com/modelcontextprotocol/ext-auth)), which already use the patterns specified here for capability negotiation and extension identifiers.

However, individual extensions may have their own backwards compatibility concerns. Extensions MUST consider and account for backwards compatibility in their design, both across core protocol versions and extension versions. Breaking changes within an extension MUST use a new extension identifier (see *Definition* section). Extensions SHOULD also document their approach to backwards compatibility and stability (e.g. an extension MAY advertise itself as "experimental" indicating that it may break without notice).

## Security Implications

Extensions MUST implement all related security best practices in the area that they extend.

Clients and servers SHOULD treat any new fields or data introduced as part of an extension as untrusted and SHOULD comprehensively validate them.

## Reference Implementation

To be provided.