# SEP-2148: MCP Contributor Ladder
Source: https://modelcontextprotocol.io/seps/2148-contributor-ladder

MCP Contributor Ladder

Final

Process

> [!NOTE]
>
> This SEP has reached Final status and is preserved as a historical record of
> the design as accepted. Changes made to the protocol after finalization are
> not reflected here. Refer to the [current
> specification](/specification/latest) and its changelog for authoritative
> requirements.

| Field | Value |
| - | - |
| **SEP** | 2148 |
| **Title** | MCP Contributor Ladder |
| **Status** | Final |
| **Type** | Process |
| **Created** | 2026-01-15 |
| **Author(s)** | David Soria Parra ([@dsp-ant](https://github.com/dsp-ant)), Sarah Novotny ([@sarahnovotny](https://github.com/sarahnovotny)) |
| **Sponsor** | David Soria Parra ([@dsp-ant](https://github.com/dsp-ant)) |
| **PR** | [#2148](https://github.com/modelcontextprotocol/modelcontextprotocol/pull/2148) |

***

## Abstract

This SEP establishes a formal contributor ladder for the Model Context Protocol project, defining clear roles, responsibilities, and advancement criteria from first-time contributor through Core Maintainer. The ladder provides transparent pathways for community members to understand how they can grow their involvement and influence within the project.

This SEP is a companion to [SEP-2149: MCP Group Governance and Charter Template](./2149-working-group-charter-template.md), which defines how Working Groups and Interest Groups operate. The two SEPs intersect: WG/IG leadership requires Member status on this ladder, and group participation is a recognized pathway to ladder advancement.

## Motivation

As MCP adoption grows, the project needs a clear framework for:

1. **Contributor Development**: Community members lack visibility into how to grow their involvement and influence within the MCP project. A defined ladder shows the path from first contribution to project leadership.

2. **Trust Building**: Merge rights and other high-privilege responsibilities are earned through demonstrated commitment and good judgment over time. A graduated system ensures contributors are set up for success and are trusted by existing maintainers and broader community before taking on greater ownership of the project.

3. **Organizational Diversity**: With multiple organizations contributing to MCP, the project needs mechanisms to prevent organizational capture while welcoming participation from outside Anthropic.

4. **Scalability**: Core Maintainer bandwidth is limited. Delegating authority to Maintainers and Working/Interest Group Leads through clear scope definitions enables the project to scale.

5. **Recognition**: Contributors invest significant effort in MCP. Formal recognition through defined roles acknowledges their contributions and encourages sustained engagement.

Without a contributor ladder, advancement decisions become ad-hoc, potentially inconsistent, and opaque to the community.

## Specification

### Guiding Principles

The contributor ladder operates under these principles:

* **Earned Trust**: Advancement based on demonstrated meaningful contributions that align with the project goals, good judgment, and sustained engagement, not tenure alone
* **Multiple Growth Pathways**: Code, specification work, documentation, and community building all lead to advancement
* **Transparency**: Criteria for advancement are explicit and consistently applied
* **Alignment With MCP Goals**: Individual contributors must demonstrate commitment to advance and evolve MCP project components beyond one's employer's interests

### Role Definitions

| Role | Summary | Key Privileges | Minimum Timeline |
| - | - | - | - |
| [**Contributor**](#contributor) | Anyone who contributes to MCP | Submit issues, PRs, participate in discussions | Immediate |
| [**Member**](#member) | Established, active contributor | GitHub org membership, triage rights, eligible for WG/IG leadership | 2-3 months of meaningful contributions |
| [**Maintainer**](#maintainer) | Area steward with operational responsibility | Merge rights, release participation | 6+ months as Member |
| [**Core Maintainer**](#core-maintainer) | Technical leadership and protocol stewardship | Final decision authority, governance participation | By invitation after sustained Maintainer contribution |
| [**Lead Maintainer**](#lead-maintainer) | Ultimate project authority (founders) | All Core Maintainer privileges, veto authority, appoints Core Maintainers | Reserved for project founders — succession only |
| [**Community Moderator**](#community-moderators) | CoC enforcement and community health | Moderation rights on community platforms, incident handling | Parallel track — Member status + appointment |

*Timelines listed are minimum contribution periods, not guarantees of advancement. They exist to protect the project from rapid privilege escalation and to ensure a high bar of demonstrated commitment. Actual advancement is discretionary and may take longer in practice; the only guarantee is that advancement will not happen on a shorter timescale than documented. Exceptions require explicit Core Maintainer approval with documented rationale.*

### Contributor

Anyone who has contributed to MCP in any form is a contributor. This includes:

* Opening issues or discussions
* Submitting pull requests
* Participating in working group discussions
* Improving documentation
* Helping other community members

**No formal requirements**, we welcome all contributions.

**How to get started:**

* Review the [Contributing Guide](https://modelcontextprotocol.io/community/contributing)
* Join community channels (Discord, GitHub Discussions)
* Look for issues tagged `good-first-issue` or `help-wanted`
* Attend working group meetings

### Member

Members are established contributors who have demonstrated ongoing commitment to the success and growth of MCP.

**Requirements:**

* Multiple contributions to MCP (code, documentation, and/or community)
* At least one merged PR or accepted contribution
* Ongoing engagement with the MCP community and not just one-off contributions
* Enabled two-factor authentication on GitHub
* No objections from existing Members within 7 days

**Sponsorship:**

* Sponsored by two existing Members or Maintainers from different organizations
* or sponsored by one Core Maintainer or Lead Maintainer

**Minimum timeline:** 2-3 months of active participation

**Responsibilities:**

* Continue contributing in good faith
* Be responsive to assigned issues and PRs
* Follow community guidelines and code of conduct
* Help onboard new contributors when possible

**Privileges:**

* GitHub organization membership with triage rights
* Can be assigned to issues and PRs
* Can use shortcut approval or review commands on PRs, such as `/lgtm`
* Listed in community membership roster
* Can create PRs in restricted repositories
* Eligible for Working Group Lead or Interest Group Facilitator roles

**Inactivity:** Members with no contributions for 3 months may be moved to emeritus status. Re-engagement follows a simplified re-familiarization process.

### Maintainer

Maintainers are trusted stewards who take operational responsibility for specific areas.

**Requirements:**

* Member for at least 6 months with sustained, high-quality contributions
* Demonstrated leadership in working groups or significant initiatives
* Shown ability to represent MCP's interests above an individual employer's or organization's interests
* Deep understanding of the MCP vision, roadmap, and design principles
* Understands how their area impacts real-world AI integration and model interaction patterns
* Completed security and governance onboarding

**Sponsorship & Approval:**

* Sponsored by an existing Maintainer or Core Maintainer
* Approved by Core Maintainers

**Responsibilities:**

* Operational ownership of area health (test stability, documentation currency)
* Responsible for the release processes and milestone planning of their respective scope
* Provide timely review of escalated decisions
* Active participation in governance discussions
* Mentor Members and develop future Maintainers
* Represent MCP in external contexts when appropriate
* Engage with the area ecosystem and stakeholders, understanding real-world usage, and representing community needs
* Ensure proposals reaching Core Maintainers are refined, well-considered, and account for ecosystem-wide impact
* Active participation in discussions on communication channels (GitHub issues, Discord)

**Privileges:**

* Merge privileges for owned areas
* Can sponsor new Maintainers
* Participate in roadmap and prioritization discussions
* Listed in `MAINTAINERS.md`
* Release participation

All pathways can lead to Maintainer, though the specific scope will align with the contribution type.

**Inactivity:** Maintainers with no contributions for 6 months may be moved to emeritus status following review by Core Maintainers. Merge rights are revoked upon emeritus transition. Re-engagement requires re-completing security and governance onboarding.

### Core Maintainer

Core Maintainers hold final decision-making authority for the MCP technical direction. This is the highest level of trust in the community.

*Note: The Core Maintainer role is intentionally limited to ensure coherent technical vision while the project scales. Core Maintainer bandwidth concerns are addressed through clearer delegation to Maintainers, Working Group Leads, and Interest Group Facilitators, not expansion of Core Maintainer numbers.*

**Requirements:**

* Sustained contribution as Maintainer or similar roles over at least 6 months
* Demonstrated judgment on complex, project-wide decisions
* Trust and respect across organizational boundaries
* Deep commitment to MCP's long-term success

**Appointment:**

* Nominated by majority of Core Maintainers, approved by Lead Maintainers
* Or direct appointment by Lead Maintainers

When evaluating candidates, Core Maintainers should consider whether the current composition adequately represents the breadth of the MCP ecosystem, including enterprise adopters deploying MCP in production domains.

**Responsibilities:**

* Final technical decision authority for contested or cross-cutting issues
* Stewardship of project vision and design principles
* Governance and policy decisions
* External representation of MCP
* Succession planning and community health
* Ensure restraint and sustainability in protocol evolution
* Participation in Core Maintainer meetings and Core Maintainer meetups

**Privileges:**

* Final approval on breaking changes and major spec revisions
* Voting rights on [SEPs](https://modelcontextprotocol.io/community/sep-guidelines) (Specification Enhancement Proposals)
* Approval of Maintainers
* Governance voting rights / expectation of governance participation
* Administrative rights to all MCP GitHub repositories
* Listed in `MAINTAINERS.md` as Core Maintainer

**Inactivity:** Core Maintainers with no participation in governance or technical decisions for 6 months may be moved to emeritus status following review by Lead Maintainers. Given the trust and visibility of this role, Core Maintainers are expected to proactively communicate reduced availability.

### Lead Maintainer

Lead Maintainers hold ultimate authority over MCP's direction and governance. This is a lifetime appointment reserved for project founders. There is no defined advancement path to this role; it is only assumed through succession when necessary (see [Succession](#succession)).

**Responsibilities:**

* All Core Maintainer responsibilities
* Appointment and removal of Core Maintainers
* Final authority on contested governance decisions
* Project-wide strategic direction

**Privileges:**

* Can act alone where Core Maintainers require multiple approvals
* Veto authority over any decision
* Appointment of successor

### Succession

If a Lead Maintainer leaves their role for any reason, the succession process begins upon their written notice or, if unable to provide notice, upon a determination by the remaining Lead Maintainer(s) or Core Maintainers that the Lead Maintainer is unable to continue serving.

If one or more Lead Maintainer(s) remain, they shall appoint a successor (by majority vote if multiple), and the remaining Lead Maintainer(s) will continue to govern until a successor is appointed.

If no Lead Maintainers remain, the Core Maintainers shall appoint a successor by majority vote within 30 days, and the project operates by two-thirds vote of Core Maintainers until a new Lead Maintainer is appointed.

### Advancement Process

#### Self-Nomination vs. Recognition

Contributors may either:

1. **Self-nominate** when they believe they meet the requirements
2. **Be nominated** by a sponsor who has observed their contributions

Both paths are equally valid. Self-nomination is encouraged and preferred, as it demonstrates initiative and self-awareness of the contribution scope.

#### Process Steps

1. **Nomination**: Nominee or sponsor opens an issue using the nomination template, including links to contributions demonstrating requirements and sponsor confirmations
2. **Community Review**: 7-day period for community input
3. **Decision**: Approving authority reviews and decides
4. **Onboarding**: New role-holder receives appropriate access and onboarding

| Advancement To | Approved By |
| - | - |
| Member | 2 existing Members+ from different organizations, **or** 1 Core/Lead Maintainer |
| Maintainer | 1 Maintainer or Core Maintainer sponsor + Core Maintainer approval |
| Core Maintainer | Lead Maintainers |
| Community Moderator | 1 Core Maintainer or Lead Maintainer |

Self-nomination is encouraged, but nominees must still secure the required sponsorship. Sponsors confirm support in the nomination issue.

### Decision-Making & Escalation

#### Delegation as Default

MCP operates on a principle of delegation: decisions should be made at the lowest appropriate level. This enables the project to move quickly while preserving Core Maintainer bandwidth for cross-cutting concerns.

* **Maintainers, WG Leads, and IG Facilitators** handle day-to-day decisions within scope
* **Core Maintainers** intervene on escalation, cross-cutting issues, or when required (spec changes, Maintainer approval)
* **Lead Maintainer** intervenes only on contested governance decisions or when Core Maintainers cannot reach consensus

When in doubt, make the decision at your level and document it. Escalate only when blocked, when the decision has project-wide implications, or when explicitly required by process.

The detailed escalation procedure for Working Group and Interest Group disputes — including the designation of a Core Maintainer without shared organizational affiliation to resolve the issue — is defined in [SEP-2149 §1.5](./2149-working-group-charter-template.md).

#### Escalation Matrix

| Issue Type | First Escalation | Second Escalation | Timeline |
| - | - | - | - |
| Technical disagreement in PR | Maintainer in scope | Core Maintainer | 5 business days |
| Technical disagreement in WG | WG Lead | Core Maintainer | 5 business days |
| Technical disagreement in IG | IG Facilitator | Core Maintainer | 5 business days |
| Disagreement with WG Lead / IG Facilitator | Core Maintainer | Lead Maintainer | 7 business days |
| Disagreement with Maintainer decision | Core Maintainer | Lead Maintainer | 7 business days |
| Core Maintainer disagreement | Lead Maintainer | N/A | 10 business days |
| Code of Conduct violation | Community Moderator | Core Maintainer | Immediate |
| Security issue | Core Maintainer | Lead Maintainer | Immediate |

**Escalation process:**

1. Document the decision, options considered, and points of disagreement
2. Present to the escalation authority with a clear ask
3. Escalation authority either: (a) provides binding guidance, (b) requests more information, or (c) escalates further if needed

### Contribution Pathways

MCP values diverse contributions. Here are recognized pathways to advancement:

#### Code Contributions

* SDK development (TypeScript, Python, etc.)
* Testing infrastructure
* Tooling and developer experience

#### Specification Work

* Drafting or refining spec text
* [SEP](https://modelcontextprotocol.io/community/sep-guidelines) authorship or co-authorship
* Protocol design participation
* Compatibility analysis

#### Documentation

* User guides and tutorials
* API documentation
* Architecture documentation
* Maintaining content currency

#### Community Building

* Onboarding new contributors
* Working group facilitation
* Community support (Discord, GitHub discussions)
* Event organization or representation

#### Quality & Security

* Bug triage and reproduction
* Security review and analysis
* Test coverage improvement
* Release validation

### Working Group and Interest Group Leadership

Working Group (WG) Leads and Interest Group (IG) Facilitators are a special form of community leadership that doesn't require Maintainer status. WG/IG leadership focuses on facilitation and coordination rather than merge authority. The full governance rules for WGs and IGs — including participation tiers, decision-making process, meeting requirements, and lifecycle — are defined in [SEP-2149: MCP Group Governance and Charter Template](./2149-working-group-charter-template.md).

**Requirements:**

* Member status minimum
* Demonstrated sustained engagement with the WG/IG's scope
* Good facilitation and communication skills
* Ability to represent multiple perspectives fairly
* Group and its leadership are sponsored by at least two Core Maintainers or one Lead Maintainer

**Relationship to Contributor Ladder:**

* WG Lead and IG Facilitator experience is valuable for advancement to Maintainer
* WG Leads and IG Facilitators without Maintainer status work with Maintainers for merge decisions
* WG Leads and IG Facilitators have authority over group operations but not spec approval
* WG Leads and Maintainers may sponsor SEPs
* WG Leads may triage SEPs in their scope area, including closing SEPs that do not fit the WG's roadmap (with documented rationale; authors may appeal to Core Maintainers)

### Community Moderators

Community Moderators are trusted individuals who help keep the MCP community healthy, safe, and welcoming. This is a dedicated community role focused on moderation and Code of Conduct enforcement rather than technical contribution.

**Requirements:**

* Member status minimum
* Demonstrated good judgment and composure in community interactions
* Understanding of the MCP Code of Conduct and community guidelines
* Ability to handle sensitive situations with discretion and fairness

**Sponsorship:**

* Sponsored by a Core Maintainer or Lead Maintainer

**Responsibilities:**

* Monitor community channels (Discord, GitHub Discussions, etc.) for adherence to the Code of Conduct
* Handle Code of Conduct incident reports, including initial triage and response
* Escalate serious or complex incidents to Core Maintainers
* Help maintain a welcoming and inclusive environment for all community members
* Coordinate with other moderators to ensure consistent enforcement
* Document moderation actions and maintain confidentiality of incident details
* Recuse from any incident in which they are personally involved; such incidents are handled directly by Core Maintainers

**Privileges:**

* Moderation rights on community platforms (Discord, GitHub Discussions)
* Access to moderation tools and private moderation channels
* Authority to issue warnings, mute, or temporarily ban users for Code of Conduct violations
* Listed in community moderator roster

**Relationship to Contributor Ladder:**

* Community Moderator is a parallel track, not a prerequisite for technical advancement
* Moderator experience is valued for advancement to any role, particularly where community judgment is important
* Moderators may simultaneously hold other roles (Member, Maintainer, etc.)

**Removal:** Community Moderators may be removed by Core Maintainers for failure to uphold moderation standards or Code of Conduct violations. Moderators may step down voluntarily at any time.

### Recognition and Visibility

The community recognizes contributors through:

* **Contributor lists** such as `MAINTAINERS.md`
* **GitHub teams** for appropriate access
* **Public acknowledgment** in release notes
* **Speaking opportunities** at community events
* **Badges** (if implemented) on community platforms

### Stepping Down and Emeritus Status

Contributors may step down from roles for any reason. This is normal and healthy.

**Process:**

1. Notify relevant leadership (WG Lead, IG Facilitator, Maintainer, or Core Maintainer as appropriate)
2. Help transition any ongoing work
3. Move to emeritus status

**Emeritus:**

* Recognized for past contributions
* May return to active status with abbreviated re-onboarding
* No ongoing responsibilities or privileges

**Involuntary Removal:** In cases of code of conduct violations or sustained non-participation, roles may be revoked following appropriate review processes.

## Rationale

### Why a Formal Ladder?

Informal advancement creates inconsistency and opacity. A formal ladder:

* Sets clear expectations for all parties
* Provides a common vocabulary for discussing advancement
* Creates accountability in advancement decisions
* Enables self-nomination, reducing gatekeeping

### Why Minimum Timelines?

Timelines are floors, not targets. They exist for security and trust-building:

* Trust is built through demonstrated behavior over time
* Security risks increase with rapid privilege escalation
* Deep project understanding requires sustained engagement
* Behavior patterns only become visible over longer periods

Meeting a minimum timeline does not create an entitlement to advancement; it establishes eligibility for consideration. Exceptions to minimums require explicit Core Maintainer approval with documented rationale.

### Why Two-Organization Sponsorship?

Requiring sponsors from different organizations:

* Prevents organizational capture of the contributor base
* Ensures contributors are recognized beyond their employer
* Maintains diverse perspectives in advancement decisions

### Model Inspiration

This ladder is modeled on Kubernetes community membership structures and adapted for MCP's needs and stage of development.

## Backward Compatibility

This SEP establishes new processes without modifying existing structures. Current contributors retain their existing access and standing.

## Security Implications

This SEP directly addresses security through:

* Graduated privilege escalation with timeline requirements
* Two-factor authentication requirement for Members
* Multi-organization sponsorship to prevent capture
* Security onboarding requirement for Maintainers

## Reference Implementation

Upon acceptance, this SEP will be implemented by:

1. Adding the contributor ladder to `docs/community/contributor-ladder.mdx`
2. Creating nomination issue templates in `.github/ISSUE_TEMPLATE/` (see Appendix for checklist templates)
3. Updating `MAINTAINERS.md` format to reflect role distinctions

## Appendix: Checklist Templates

### Member Nomination Checklist

```
**Nominee:** [GitHub handle]
**Sponsors:** [GitHub handles]
  - **Organizations represented:** [Must be 2+ different orgs among sponsors]

**Contributions:**
- [ ] Link to merged PR(s)
- [ ] Link to issues filed/triaged
- [ ] Link to discussions participated in
- [ ] Duration of participation: [X months]

**Sponsor Attestations:**
Sponsors confirm
- [ ] Sponsors confirm nominee demonstrates community values
- [ ] Sponsors confirm nominee demonstrates sustained engagement
```

### Maintainer Nomination Checklist

```
**Nominee:** [GitHub handle]
**Scope:** [Specific area]
**Sponsor:** [GitHub handle, must be Maintainer or Core Maintainer]

**Requirements:**
- [ ] Member for 6+ months with sustained, high-quality contributions
- [ ] Links to demonstrated leadership in WG, IG, or significant initiatives
- [ ] Evidence of representing MCP's interests above employer/organization interests
- [ ] Deep understanding of MCP vision, roadmap, and design principles
- [ ] Security and governance onboarding completed (or scheduled)

**Core Maintainer Approval:**
- [ ] Approved by Core Maintainers
```

### Community Moderator Nomination Checklist

```
**Nominee:** [GitHub handle]
**Sponsor:** [GitHub handle, must be Core Maintainer or Lead Maintainer]

**Requirements:**
- [ ] Member status
- [ ] Links to demonstrated good judgment and composure in community interactions
- [ ] Confirmed understanding of the MCP Code of Conduct and community guidelines

**Sponsor Attestation:**
- [ ] Sponsor confirms nominee can handle sensitive situations with discretion and fairness
```