# SEP-2149: MCP Group Governance and Charter Template
Source: https://modelcontextprotocol.io/seps/2149-working-group-charter-template

MCP Group Governance and Charter Template

Final

Process

> [!NOTE]
>
> This SEP has reached Final status and is preserved as a historical record of
> the design as accepted. Changes made to the protocol after finalization are
> not reflected here. Refer to the [current
> specification](/specification/latest) and its changelog for authoritative
> requirements.

| Field | Value |
| - | - |
| **SEP** | 2149 |
| **Title** | MCP Group Governance and Charter Template |
| **Status** | Final |
| **Type** | Process |
| **Created** | 2025-01-15 |
| **Author(s)** | David Soria Parra ([@dsp-ant](https://github.com/dsp-ant)), Sarah Novotny ([@sarahnovotny](https://github.com/sarahnovotny)) |
| **Sponsor** | David Soria Parra ([@dsp-ant](https://github.com/dsp-ant)) |
| **PR** | [#2149](https://github.com/modelcontextprotocol/modelcontextprotocol/pull/2149) |

***

## Abstract

This SEP establishes governance rules and a standardized charter template for MCP's two collaborative group types: **Working Groups (WGs)** and **Interest Groups (IGs)**. Working Groups produce concrete deliverables — SEPs, implementations, and code. Interest Groups facilitate discussion and knowledge-sharing to identify problems and gather requirements. The governance rules define the requirements that all groups must follow, with lighter expectations for IGs where appropriate. The charter template defines the structure each group uses to document its specific mission, scope, leadership, and work. Together they address community feedback about unclear authority delegation and inconsistent processes across groups.

This SEP is a companion to [SEP-2148: MCP Contributor Ladder](./2148-contributor-ladder.md), which defines the org-wide contributor roles (Member, Maintainer, Core Maintainer, Lead Maintainer) referenced throughout this document. Group leadership roles intersect with the contributor ladder: WG Leads and IG Facilitators must hold at least Member status on the ladder, and group participation is a recognized pathway to ladder advancement.

## Motivation

Community interviews and feedback identified several challenges with the current group structure:

1. **Unclear Authority**: It's not always clear what decisions a working group can make autonomously versus what requires Core Maintainer approval. This leads to hesitation and bottlenecks.

2. **Inconsistent Decision-Making**: Different groups operate with different norms. Decisions made in one meeting may be contradicted in another, with no clear process for resolution.

3. **Participation Confusion**: Community members are uncertain about who should participate in groups, what levels of involvement exist, and how to become more involved.

4. **Scope Creep**: Without explicit boundaries, groups may gradually expand into areas owned by other groups or outside their mandate.

5. **Missing Escalation Paths**: When groups get stuck, there's no clear path to resolution, leading to prolonged disagreements or abandoned initiatives.

6. **WG/IG Distinction**: The difference between Working Groups and Interest Groups is not always clear to participants, leading to mismatched expectations about outputs and commitment.

A standardized charter template and shared governance rules address these issues by establishing consistent processes across all groups while requiring each group to explicitly define its specific scope and boundaries.

## Specification

MCP maintains two types of collaborative groups:

* **Working Groups (WGs)** produce concrete deliverables — SEPs, reference implementations, and code. Active contribution is expected.
* **Interest Groups (IGs)** facilitate discussion and knowledge-sharing around a topic area. They produce problem statements, use cases, and recommendations. Active contribution is expected.

This specification has two parts:

1. **Group Governance** — rules that apply to all MCP groups (WGs and IGs), with differences noted where applicable
2. **Charter Template** — the structure each group fills in to define its specific mission, scope, and operations

***

### Part 1: Group Governance

The following rules apply to all MCP Working Groups and Interest Groups. Individual charters cannot override these requirements. Where rules differ between WGs and IGs, this is noted explicitly.

#### 1.1 Leadership

Each group has one or more **Leads** (referred to as **Facilitators** for Interest Groups).

**Requirements for all Leads and Facilitators:**

* Hold at least Member status on the [MCP Contributor Ladder](./2148-contributor-ladder.md)
* Demonstrated sustained engagement with the group's scope area
* Ability to facilitate across organizational boundaries
* Commitment to running the group's operations
* Group and its leadership sponsored by at least two Core Maintainers or one Lead Maintainer

**Additional requirements for WG Leads:**

* Commitment to 2-3 hours/week for WG activities

#### 1.2 Leadership Responsibilities

**All Leads are responsible for:**

* Schedule and facilitate regular meetings
* Set agendas in collaboration with participants and publish them in advance
* Ensure meeting notes are published within 48 hours
* Maintain the group's documentation
* Maintain a members list and respective access list in [https://github.com/modelcontextprotocol/access](https://github.com/modelcontextprotocol/access)
* Proactively recruit and retain broad, representative membership across organizations and perspectives

**WG Leads are additionally responsible for:**

* Drive proposals through the [SEP](https://modelcontextprotocol.io/community/sep-guidelines) (Specification Enhancement Proposal) process to resolution
* Triage SEPs in the WG's scope area, including closing SEPs that do not fit the roadmap (with documented rationale; authors may appeal to Core Maintainers)
* Escalate blocked decisions to Core Maintainers with clear context
* Maintain the working group's roadmap
* Solicit feedback from one or more Core Maintainers on the general direction of the group on a continuous basis
* Provide quarterly status updates to the Community and Core Maintainer Group

#### 1.3 Participation Levels

All groups use the following participation tiers. Note that **WG Member** is a group-specific participation level distinct from the org-wide **Member** role defined in the [Contributor Ladder](./2148-contributor-ladder.md) — an individual may be a WG Member in a specific group without holding org-wide Member status, and vice versa.

| Level | Description | Privileges |
| - | - | - |
| **Observer** | Anyone interested in following the group's work | Read access, may attend meetings, limited discussion participation |
| **Participant** | Active contributor to group discussions | Can propose agenda items, participate in async votes |
| **WG Member** | Sustained contributor with demonstrated expertise | Counted for quorum (WGs only) |
| **Lead/Facilitator** | Operational leadership of the group | Sets agenda, facilitates, escalates |

Interest Groups primarily operate with Observers, Participants, and Facilitators. IGs may adopt the WG Member tier if their work warrants formal decision-making, but are not required to.

**Becoming a WG Member (WGs, and IGs that adopt the WG Member tier):**

* Sustained participation over 3 months
* Meaningful contributions (code, spec text, reviews, or documentation)
* Nomination by existing WG Member or Lead
* No objections from Leads, Core Maintainers, or Lead Maintainers within 7 days

**WG Member Responsibilities:**

* Continue contributing in good faith
* Maintain name, organization, and Discord name in the respective group's member list

**Active vs. Emeritus:** WG Members who do not participate for 3 consecutive months are moved to emeritus status and may return by demonstrating renewed participation.

#### 1.4 Decision-Making Process

This section applies primarily to Working Groups, which make binding decisions (consensus on technical designs, spec changes, etc.). Interest Groups typically operate by rough consensus in discussions and do not make binding decisions — their output is recommendations, problem statements, and use cases. IGs that adopt the WG Member tier may use this process for internal decisions.

**WG Consensus** is achieved through the following progression. Each step is attempted before moving to the next:

**Step 1: Lazy Consensus (default)**

* Proposals announced with clear deadline (5 days minimum for minor items, 10 days for significant items)
* Silence is consent
* Any WG Member may block with documented objection
* Blocks must propose alternatives or clear criteria for resolution
* If no blocks are raised by the deadline, the proposal is accepted

**Step 2: Formal Vote (when lazy consensus is blocked)**

A formal vote is triggered when:

* A WG Member blocks during the lazy consensus period
* A Lead or three or more WG Members request a formal vote

Voting rules:

* Quorum: 50% of active WG Members
* Passage: Simple majority for routine matters; 2/3 majority for scope changes
* Core Maintainer feedback is advisory unless explicitly stated as binding
* All votes documented with rationale

**Step 3: Escalation (when voting does not resolve)**

If a vote fails to resolve the matter (no quorum, does not pass, or the result is contested), the Lead escalates to Core Maintainers following the escalation path defined below.

#### 1.5 Escalation Path

For technical and design disagreements within a group's scope, groups should resolve disagreements locally before involving Core Maintainers. For WGs, this means using the decision-making progression (lazy consensus → vote → escalation). For IGs, the Facilitator should attempt to find rough consensus before escalating.

Some disagreements are not appropriate for group-level resolution and should be escalated directly to Core Maintainers:

* Scope disputes (whether a topic falls within the group's charter)
* Authority disputes (whether the group has the right to decide a matter)
* Cross-group conflicts (disagreements spanning multiple WGs or IGs)
* Code of conduct or behavioral concerns
* Membership or participation disputes

When escalation is necessary:

1. Lead documents the decision, options considered, and points of disagreement
2. Lead presents the escalation to the Core Maintainer group with a clear ask
3. The Core Maintainer group designates a CM—who should not share organizational affiliation with the parties involved—to resolve the issue and report back to the group
4. The designated CM either: (a) provides binding guidance, (b) requests more information, or (c) recommends the full Core Maintainer group deliberate
5. Timeline: Escalations should receive initial response within 5 business days

#### 1.6 Meeting Requirements

Leads determine meeting frequency, format, and duration based on the group's current needs and lifecycle stage. There is no fixed cadence requirement — a WG near a specification release may meet weekly, while an IG in early exploration may meet monthly or work primarily asynchronously.

Regardless of format or frequency, all group meetings must:

* Be open to all community participants (no closed or organization-internal meetings)
* Be published on [meet.modelcontextprotocol.io](https://meet.modelcontextprotocol.io) at least 7 days in advance
* Have agendas published and publicly available. The agenda or a link to the agenda should be published as a [GitHub Discussion in the Meeting Notes category](https://github.com/modelcontextprotocol/modelcontextprotocol/discussions/)
* Have notes published within 48 hours to the same discussion

Leads should actively involve WG Members and Participants in operational duties such as preparing agendas, taking meeting notes, and facilitating discussions.

#### 1.7 Communication Channels

All groups use the following channels:

| Channel | Purpose | Response Expectation |
| - | - | - |
| Discord `#{name}-wg` or `#{name}-ig` | Quick questions, coordination | Best effort |
| GitHub Discussions | Long-form technical discussion | Weekly triage |

In addition to Discord, groups can establish a discussion category in the [GitHub Discussions](https://github.com/modelcontextprotocol/modelcontextprotocol/discussions/). Leads will be granted the appropriate roles to manage and moderate discussions.

#### 1.8 Reporting

**Working Groups** provide quarterly updates (end of January, April, July, October) including:

* Progress against deliverables
* Blocked items and escalations
* Membership changes
* Upcoming priorities
* Resource needs

The quarterly updates are provided as a document posted in the [GitHub Discussions](https://github.com/modelcontextprotocol/modelcontextprotocol/discussions/) category of the Working Group. They are optionally discussed
with the Core Maintainers in a core maintainer meeting.

**Interest Groups** do not have formal reporting requirements but should keep their charter and member list current.

#### 1.9 Lifecycle

**Working Group Formation:**

* There must be a widely acknowledged concern requiring coordination
* PR for creation of WG into `docs/community/<name>/overview.mdx`, gated by CODEOWNERS requiring approval by Maintainers
* PR for charter into `docs/community/<name>/charter.mdx`, gated by CODEOWNERS requiring approval from a single Core Maintainer (who should notify all Core Maintainers)
* Initial member list approved by WG Lead

**Interest Group Formation:**

* Fill out the creation template in the `#wg-ig-group-creation` channel on [Discord](https://discord.gg/modelcontextprotocol)
* A Core Maintainer reviews the proposal; the IG and its Facilitator(s) must be sponsored by at least two Core Maintainers or one Lead Maintainer
* Once sponsored, the Facilitator(s) organize the IG and create a charter

**Retirement:**

* **WGs**: WG Lead or Core Maintainer proposes retirement with rationale; Core Maintainer or Lead Maintainer approval required. WGs are also retired when they have no active work for a sustained period or have completed all planned deliverables.
* **IGs**: Core Maintainers or Lead Maintainers may retire an IG that is no longer active or needed.
* In both cases, documentation is archived and channels are marked inactive.

#### 1.10 Charter Amendments

Changes to a group's charter (WG or IG) require:

* Proposal by Lead/Facilitator or Core Maintainer
* Approval by Core Maintainers

***

### Part 2: Charter Template

Every MCP Working Group and Interest Group must maintain a charter document following this template structure. Charters are stored as MDX files at `docs/community/<group-name>/charter.mdx` in the modelcontextprotocol repository and added to the `docs/docs.json` file. A copyable version of this template is published at [`docs/community/charter-template.mdx`](/community/charter-template).

The charter captures information specific to each group. Governance rules from Part 1 apply automatically and do not need to be repeated in the charter. Sections marked **(WG only)** are required for Working Groups but optional for Interest Groups.

#### 1. Group Type

State whether this is a **Working Group** or an **Interest Group**.

#### 2. Mission Statement

A 2-3 sentence summary of the group's purpose, articulating:

* The problem space being addressed
* Why cross-cutting collaboration is needed
* For WGs: what concrete deliverables the group will produce
* For IGs: what discussions and knowledge-sharing the group will facilitate

*WG Example:*

> The Transport Working Group exists to evolve MCP's transport mechanisms to support diverse deployment scenarios—from local subprocess communication to horizontally-scaled cloud deployments—while maintaining protocol coherence and backward compatibility.

*IG Example:*

> The Enterprise IG explores the challenges of deploying MCP in enterprise environments, gathering use cases and requirements to inform future specification work.

#### 3. Scope

**In Scope**: Enumerated responsibilities.

For WGs, this includes:

* Specification Work: Specific spec sections or SEPs owned
* Reference Implementations: SDK components or reference implementations
* Cross-Cutting Concerns: Areas requiring coordination with other groups
* Documentation: Documentation responsibilities

For IGs, this includes:

* Topic areas for discussion
* Types of output (problem statements, use cases, recommendations)

**Out of Scope**: Explicit statements of what is NOT within the group's purview to prevent mission creep.

**Related Groups**: List of other WGs or IGs with intersecting work and nature of overlap.

#### 4. Leadership

**Leads/Facilitators** table with:

* Role, Name, Organization, GitHub handle, Term

Leadership requirements and responsibilities are defined in the governance rules (Sections 1.1 and 1.2).

#### 5. Authority & Decision Rights (WG only)

Each WG must explicitly define its decision authority. The decision-making process and escalation path are defined in the governance rules (Sections 1.4 and 1.5). This section documents which decisions the WG can make at which authority level.

*Example:*

| Decision Type | Authority Level |
| - | - |
| Meeting logistics & scheduling | WG Leads (autonomous) |
| Proposal prioritization within WG | WG Leads (autonomous) |
| SEP triage & closure (in scope) | WG Leads (autonomous, with documented rationale) |
| Technical design within scope | WG consensus |
| Spec changes (additive) | WG consensus → Core Maintainer approval |
| Spec changes (breaking/fundamental) | WG consensus → Core Maintainer approval + wider review |
| Scope expansion | Core Maintainer approval required |
| WG Member approval | WG Member sponsors |

IGs do not make binding decisions and do not need this section.

#### 6. Membership

List current group members and their participation levels, if any. Leave out if no members exist yet.
Participation tiers and membership criteria are defined in the governance rules (Section 1.3).

#### 7. Operations

Document the group's current meeting approach. Meeting requirements and communication channels are defined in the governance rules (Sections 1.6 and 1.7).

*Example:*

| Meeting | Frequency | Duration | Purpose |
| - | - | - | - |
| Working Session | Weekly/Biweekly | 60 min | Technical discussion, proposal review |
| Office Hours | Monthly | 30 min | Open Q\&A for newcomers and observers |

#### 8. Deliverables & Success Metrics (WG only)

**Active Work Items:**

| Item | Status | Target Date | Champion |
| - | - | - | - |
| SEP-XXX: Name | Draft/Review/Approved | Date | Name |

**Success Criteria:** Measurable outcomes for WG success.

Quarterly reporting requirements are defined in the governance rules (Section 1.8).

IGs do not track formal deliverables but may list current discussion topics or planned outputs (problem statements, recommendations, etc.) in their charter.

#### 9. Changelog

Track charter versions with date and changes.

## Rationale

### Why Separate Governance from Charter Template?

Separating fixed governance rules from the per-group charter template makes it clear what is consistent across all groups (decision-making, membership tiers, escalation) versus what each group defines for itself (scope, leadership roster, deliverables). This prevents groups from accidentally diverging on process while preserving flexibility where it matters.

### Why Cover Both WGs and IGs?

Working Groups and Interest Groups serve different purposes but share common operational needs — leadership, meeting requirements, communication channels, and escalation paths. A unified governance framework ensures consistency while clearly articulating where IGs have lighter requirements (no formal decision authority, no deliverables tracking, no quarterly reporting).

### Why a Standardized Template?

Standardization:

* Ensures all groups address critical governance questions
* Makes it easier for community members to understand any group's operations
* Reduces overhead for forming new groups
* Creates accountability through explicit documentation

### Why Explicit Authority Tables?

The authority table directly addresses the "unclear authority" feedback. By enumerating decision types and required approvals, WGs and community members know exactly what can be decided autonomously versus what needs escalation. IGs are exempt from this because they produce recommendations, not binding decisions.

### Why Tiered Participation?

Different engagement levels serve different community needs:

* **Observers** can learn without commitment
* **Participants** can contribute without full WG Member responsibilities
* **WG Members** take on accountability and get decision rights (primarily WGs)
* **Leads/Facilitators** provide operational continuity

### Why Lazy Consensus as Default?

Lazy consensus:

* Enables efficient decision-making for routine matters
* Reduces meeting burden
* Documents decisions through announcement/deadline structure
* Preserves blocking rights for substantive concerns

Voting is reserved for contested or high-impact decisions.

### Model Inspiration

This template is adapted from Kubernetes governance structures and tailored for MCP's specific needs identified through community interviews.

## Backward Compatibility

### Transition for Existing Groups

Working Groups and Interest Groups that exist at the time this SEP is accepted are grandfathered in — they are recognized as valid groups and do not need to re-apply through the formation process defined in Section 1.9.

However, existing groups must create a charter conforming to the template in Part 2 within **8 weeks** of this SEP's acceptance. During this transition period:

* Existing groups continue to operate under their current processes
* Leads/Facilitators are responsible for drafting the charter
* Core Maintainers will review and approve both WG and IG charters
* Groups that do not produce a charter within 8 weeks will be considered inactive and subject to retirement

## Security Implications

No direct security implications. However, clear authority delegation and decision processes indirectly support security by ensuring decisions are made at appropriate levels with proper accountability.

## Reference Implementation

This SEP is implemented by:

1. `docs/community/working-interest-groups.mdx` — governance rules (Part 1) published as the Working and Interest Groups page on modelcontextprotocol.io
2. `docs/community/charter-template.mdx` — copyable charter template (Part 2) linked from the above
3. Both pages added to `docs/docs.json` under the Community → Governance navigation group
4. Existing WGs and IGs must create conforming charters at `docs/community/<name>/charter.mdx` within 8 weeks of acceptance