# SEP-2164: Standardize Resource Not Found Error Code
Source: https://modelcontextprotocol.io/seps/2164-resource-not-found-error

Standardize Resource Not Found Error Code

Final

Standards Track

> [!NOTE]
>
> This SEP has reached Final status and is preserved as a historical record of
> the design as accepted. Changes made to the protocol after finalization are
> not reflected here. Refer to the [current
> specification](/specification/latest) and its changelog for authoritative
> requirements.

| Field | Value |
| - | - |
| **SEP** | 2164 |
| **Title** | Standardize Resource Not Found Error Code |
| **Status** | Final |
| **Type** | Standards Track |
| **Created** | 2026-01-28 |
| **Author(s)** | Peter Alexander ([@pja-ant](https://github.com/pja-ant)) |
| **Sponsor** | None (seeking sponsor) |
| **PR** | [#2164](https://github.com/modelcontextprotocol/modelcontextprotocol/pull/2164) |

***

## Abstract

The current MCP specification [recommends `-32002`](https://modelcontextprotocol.io/specification/draft/server/resources#error-handling) as the error code for resource not found. However, `-32002` falls within the JSON-RPC "server error" range (`-32000` to `-32099`) which is reserved for implementation-defined errors, not protocol-level semantics. Additionally, SDK implementations are inconsistent — only 4 of 6 official SDKs use `-32002`, while the TypeScript SDK uses `-32602` and the Python SDK uses `0`.

This SEP standardizes on `-32602` (Invalid Params), the correct JSON-RPC error code for this case, and aligns the specification with the JSON-RPC standard.

## Motivation

Current SDK implementations vary in their error handling for resource not found:

| SDK | Current Error Code | Source |
| - | - | - |
| TypeScript | `-32602` (InvalidParams) | [mcp.ts#L561](https://github.com/modelcontextprotocol/typescript-sdk/blob/main/packages/server/src/server/mcp.ts#L561) |
| Python | `0` (generic) | [server.py#L790](https://github.com/modelcontextprotocol/python-sdk/blob/main/src/mcp/server/lowlevel/server.py#L790) |
| C# | `-32002` (custom RESOURCE_NOT_FOUND) | [McpServerImpl.cs#L289](https://github.com/modelcontextprotocol/csharp-sdk/blob/main/src/ModelContextProtocol.Core/Server/McpServerImpl.cs#L289) |
| Rust | `-32002` (custom RESOURCE_NOT_FOUND) | [model.rs#L450](https://github.com/modelcontextprotocol/rust-sdk/blob/main/crates/rmcp/src/model.rs#L450) |
| Java | `-32002` (custom RESOURCE_NOT_FOUND) | [McpAsyncServer.java#L732](https://github.com/modelcontextprotocol/java-sdk/blob/main/mcp-core/src/main/java/io/modelcontextprotocol/server/McpAsyncServer.java#L732) |
| Go | `-32002` (custom RESOURCE_NOT_FOUND) | [server.go#L786](https://github.com/modelcontextprotocol/go-sdk/blob/main/mcp/server.go#L786) |
| Kotlin | `-32603` (INTERNAL_ERROR) | [Server.kt#L618-L621](https://github.com/modelcontextprotocol/kotlin-sdk/blob/main/kotlin-sdk-server/src/commonMain/kotlin/io/modelcontextprotocol/kotlin/sdk/server/Server.kt#L618-L621) |
| PHP | `-32002` (custom RESOURCE_NOT_FOUND) | [Error.php#L37](https://github.com/modelcontextprotocol/php-sdk/blob/main/src/Schema/JsonRpc/Error.php#L37) |
| Ruby | N/A (left to implementor) | [server.rb#L375-L379](https://github.com/modelcontextprotocol/ruby-sdk/blob/main/lib/mcp/server.rb#L375-L379) |
| Swift | N/A (no built-in handler) | N/A |

This inconsistency means clients cannot reliably detect resource-not-found conditions across implementations. Of the 8 SDKs with built-in resource handling, four different error codes are used: `-32002` (C#, Rust, Java, Go, PHP), `-32602` (TypeScript), `-32603` (Kotlin), and `0` (Python). Ruby and Swift leave error handling to the server implementor. Clients that need to distinguish "resource not found" from other errors must handle all variants.

## Specification

If the requested resource does not exist, servers MUST return a JSON-RPC error with code `-32602` (Invalid Params):

```json theme={null}
{
  "jsonrpc": "2.0",
  "id": 2,
  "error": {
    "code": -32602,
    "message": "Resource not found",
    "data": {
      "uri": "file:///nonexistent.txt"
    }
  }
}
```

The `data` field SHOULD include the `uri` that was not found.

Servers MUST NOT return an empty `contents` array for a non-existent resource. An empty array is ambiguous — it could mean the resource exists but has no content, or that it doesn't exist at all.

## Rationale

### Why `-32602` (Invalid Params)?

`-32602` is the standard JSON-RPC error code for invalid parameters. A non-existent URI is semantically an invalid parameter — the client provided a URI that doesn't correspond to any resource. This aligns with the TypeScript SDK's existing behavior and avoids introducing custom error codes outside the JSON-RPC reserved range.

### Why Not a Custom Error Code?

Several SDKs use `-32002` (RESOURCE_NOT_FOUND), but:

* Custom codes in the `-32000` to `-32099` range are "reserved for implementation-defined server errors" per JSON-RPC spec, not for protocol-level semantics
* Adding a protocol-defined custom code requires all clients to be updated to recognize it
* `-32602` already has the correct meaning and is universally understood by JSON-RPC libraries

## Backward Compatibility

This changes what is specified — the current spec recommends `-32002`, and this SEP changes it to `-32602`. However, since the current recommendation is not consistently followed across SDKs (only 5 of 10 use `-32002`), clients cannot rely on any single error code today. This means the practical impact on clients is minimal — any client robust enough to work across existing SDKs already handles multiple error codes or treats all errors generically.

### Migration Path

1. SDKs should update their resource-not-found error code to `-32602`
2. During the transition, clients SHOULD handle both `-32602` and `-32002` as resource-not-found
3. The specification should document `-32602` as the canonical error code

## Security Implications

None. This change only affects error code values, not access control or data exposure.