# SEP-2207: OIDC-Flavored Refresh Token Guidance
Source: https://modelcontextprotocol.io/seps/2207-oidc-refresh-token-guidance

OIDC-Flavored Refresh Token Guidance

Final

Standards Track

> [!NOTE]
>
> This SEP has reached Final status and is preserved as a historical record of
> the design as accepted. Changes made to the protocol after finalization are
> not reflected here. Refer to the [current
> specification](/specification/latest) and its changelog for authoritative
> requirements.

| Field | Value |
| - | - |
| **SEP** | 2207 |
| **Title** | OIDC-Flavored Refresh Token Guidance |
| **Status** | Final |
| **Type** | Standards Track |
| **Created** | 2026-02-04 |
| **Author(s)** | Wils Dawson ([@wdawson](https://github.com/wdawson)) |
| **Sponsor** | Paul Carleton ([@pcarleton](https://github.com/pcarleton)) |
| **PR** | [#2207](https://github.com/modelcontextprotocol/modelcontextprotocol/pull/2207) |

***

## Abstract

This proposal provides guidance for MCP implementations regarding refresh token
issuance and requests, particularly when Authorization Servers support the
`offline_access` scope. The `offline_access` scope originated in OIDC but can be
adopted by any OAuth 2.1 Authorization Server as a mechanism to let clients
explicitly request refresh tokens. This SEP clarifies the expected behavior for
both Authorization Servers and MCP Clients when working with this pattern.

## Motivation

MCP's authorization mechanism is based on OAuth 2.1, but many real-world
deployments use Authorization Servers that also implement OpenID Connect (OIDC).
A key difference between pure OAuth and OIDC is how refresh tokens are handled:

* In **pure OAuth 2.1**, there is no standard mechanism for a client to
  explicitly request a refresh token. The Authorization Server determines
  whether to issue one based on the client's capabilities (e.g., the
  `refresh_token` grant type in client metadata) and its own policies.
* In **OIDC** (and Authorization Servers that adopt this convention), the
  `offline_access` scope exists to allow clients to explicitly request refresh
  tokens, in addition to the OAuth logic.

This creates several problems in the MCP ecosystem:

1. **Clients aren't requesting refresh tokens**: Major MCP clients (Cursor,
   Claude, VS Code, etc.) aren't explicitly asking for refresh tokens via the
   `offline_access` scope because they don't know whether the Authorization
   Server supports, expects, or requires it.

2. **Resource servers shouldn't specify `offline_access`**: The `offline_access`
   scope is not a resource-specific scope—it's a concern between the client and
   Authorization Server. Including it in the `WWW-Authenticate` header's `scope`
   parameter or in the Protected Resource Metadata's `scopes_supported` would be
   semantically incorrect since it implies the resource *requires* refresh
   tokens, which it never would.

3. **Authorization Servers can be inconsistent**: When processing an
   authorization code grant, different Authorization Servers may have different
   behavior when issuing refresh tokens to different clients, especially when
   the client doesn't specify `refresh_token` as a grant type or request the
   `offline_access` scope.

4. **Interoperability gap**: Without this guidance, implementations may behave
   inconsistently, leading to poor user experience (frequent re-authentication)
   or security issues (issuing refresh tokens to clients that can't securely
   store them).

## Specification

### MCP Client Requirements

MCP Clients that intend to use refresh tokens and are capable of storing them
securely **SHOULD** follow these guidelines:

1. **Advertise capability**: Clients **SHOULD** include `refresh_token` in their
   `grant_types` client metadata to indicate they support refresh tokens.

2. **Scope augmentation**: When the client desires a refresh token and the
   Authorization Server metadata contains `offline_access` in its
   `scopes_supported` field, the client **MAY** add the `offline_access` scope
   to the list of scopes from the resource server before making authorization
   requests to the Authorization Server.

3. **No guarantee**: Clients **MUST NOT** assume that advertising support or
   requesting `offline_access` guarantees they will receive a refresh token. The
   Authorization Server retains discretion based on its policies.

### MCP Server (Resource Server) Requirements

MCP Servers (acting as OAuth 2.0 Protected Resources):

1. **SHOULD NOT** include `offline_access` in the `scope` parameter of
   `WWW-Authenticate` headers, as refresh tokens are not a resource requirement.

2. **SHOULD NOT** include `offline_access` in `scopes_supported` in Protected
   Resource Metadata, as it is not a resource-specific scope.

## Rationale

### Why not require `offline_access` in the 401 response?

The `offline_access` scope is fundamentally different from resource-specific
scopes. It represents a client's desire for long-lived access, not a
requirement of the resource. Per
[OAuth 2.1 Section 5.3.1](https://datatracker.ietf.org/doc/html/draft-ietf-oauth-v2-1-13#section-5.3.1),
the `scope` attribute in `WWW-Authenticate` indicates "the required scope of the
access token for accessing the requested resource." Since the resource doesn't
require `offline_access`, including it would be semantically incorrect.

### Why check client metadata for grant types? Why not always issue refresh tokens?

OAuth 2.1 requires clients to register their supported grant types. A client
that doesn't support the `refresh_token` grant either:

* Cannot securely store refresh tokens
* Has no mechanism to use them

Issuing refresh tokens to such clients wastes Authorization Server resources
(tracking tokens that will never be used) and may pose security risks if the
tokens are leaked.

### Why allow `offline_access` as an alternative signal?

Some Authorization Servers—whether fully OIDC-compliant or simply adopting this
convention—only issue refresh tokens when `offline_access` is explicitly
requested. Supporting this pattern provides a compatible path for such
deployments. Clients can detect Authorization Servers that support this
convention by checking for `offline_access` in `scopes_supported` in the
Authorization Server Metadata and adapt their behavior accordingly.

### Alternative approaches considered

1. **Mandate `offline_access` in resource responses**: Rejected because it
   misrepresents the resource's requirements and creates an anti-pattern.

2. **Always issue refresh tokens**: Rejected because it ignores client
   capabilities and Authorization Server security policies.

3. **Separate OIDC-specific specification**: Rejected in favor of a unified
   approach that works for both pure OAuth and OIDC deployments.

4. **Provide guidance for Authorization Servers**: Rejected in favor of
   relying on OAuth and OIDC specs for this guidance as it can vary.

## Backward Compatibility

This proposal is fully backward-compatible:

* Clients that already request `offline_access` continue to work
* Authorization Servers that already check client capabilities continue to work
* MCP Servers are not required to make any changes
* The guidance is additive and does not change existing required behavior

Implementations that don't follow this guidance may experience suboptimal
behavior (missing refresh tokens or unnecessary token issuance) but will remain
functional.

## Security Implications

### Positive security implications

1. **Reduced token leakage risk**: By not issuing refresh tokens to clients that
   don't advertise support, we reduce the risk of long-lived tokens being stored
   insecurely.

2. **Defense in depth**: The risk-based assessment step gives Authorization Servers
   flexibility to implement additional security controls.

### Considerations

1. **Client metadata may not be sufficient**: Since client metadata is
   self-reported, a malicious actor could register a client claiming
   `refresh_token` grant support to obtain long-lived tokens. Authorization
   Servers MAY use the risk-based assessment step (see Specification) to apply
   additional restrictions—such as domain allowlists, reputation checks, or
   verification requirements—rather than solely relying on client metadata
   claims when deciding whether to issue refresh tokens.

2. **Scope injection**: Clients adding `offline_access` should ensure this
   doesn't interfere with other scope-related logic or create unexpected
   authorization prompts.

## Reference Implementation

Reference implementations demonstrating this guidance will be provided in the
official MCP SDKs:

* **TypeScript SDK**: Client-side `offline_access` scope handling
* **Python SDK**: Client-side `offline_access` scope handling
* **Authorization Server example**: Demonstration of client capability checking
* **Client conformance test**: Allowing for easy validation of SDK implementations

Links to implementations will be added once the SEP is accepted.

## Acknowledgments

This proposal was developed through discussion in the MCP Discord's
authorization channel, with input from:

* Aaron Parecki (OAuth/OIDC expertise)
* Paul Carleton (MCP authorization guidance)
* Simon Russell (OIDC deployment experience)