# SEP-2243: HTTP Header Standardization for Streamable HTTP Transport
Source: https://modelcontextprotocol.io/seps/2243-http-standardization

HTTP Header Standardization for Streamable HTTP Transport

Final

Standards Track

> [!NOTE]
>
> This SEP has reached Final status and is preserved as a historical record of
> the design as accepted. Changes made to the protocol after finalization are
> not reflected here. Refer to the [current
> specification](/specification/latest) and its changelog for authoritative
> requirements.

| Field | Value |
| - | - |
| **SEP** | 2243 |
| **Title** | HTTP Header Standardization for Streamable HTTP Transport |
| **Status** | Final |
| **Type** | Standards Track |
| **Created** | 2026-02-04 |
| **Author(s)** | MCP Transports Working Group |
| **Sponsor** | None |
| **PR** | [#2243](https://github.com/modelcontextprotocol/modelcontextprotocol/pull/2243) |

***

## Abstract

This SEP proposes exposing critical routing and context information in standard HTTP header locations for the Streamable HTTP transport. By mirroring key fields from the JSON-RPC payload into HTTP headers, network intermediaries such as load balancers, proxies, and observability tools can route and process MCP traffic without deep packet inspection, reducing latency and computational overhead.

## Motivation

Current MCP implementations over HTTP bury all routing information within the JSON-RPC payload. This creates friction for network infrastructure:

* **Load balancers** must terminate TLS and parse the entire JSON body to extract routing information (e.g., region, tool name)
* **Proxies and gateways** cannot make routing decisions without deep packet inspection
* **Observability tools** have limited visibility into MCP traffic patterns
* **Rate limiters and WAFs** cannot apply policies based on MCP-specific fields

By exposing key fields in HTTP headers, we enable standard network infrastructure to work with MCP traffic using existing, well-supported mechanisms.

## Specification

### Standard Headers

The Streamable HTTP transport will require POST requests to include the following headers mirrored from the request body:

| Header Name | Source Field | Required For |
| - | - | - |
| `Mcp-Method` | `method` | All requests and notifications |
| `Mcp-Name` | `params.name` or `params.uri` | `tools/call`, `resources/read`, `prompts/get` requests |

These headers are **required** for compliance with the MCP version in which they are introduced.

**Server Behavior**: Servers that process the request body MUST reject requests where the values specified in the headers do not match the values in the request body.

> **Rationale**: This requirement prevents potential security vulnerabilities and error conditions that could arise when different components in the network rely on different sources of truth. For example, a load balancer or gateway might use the header values to make routing decisions, while the MCP server uses the body values for execution. This requirement applies to any network intermediary that processes the message body, as well as the MCP server itself.

> **Implementation Note**: When validating integer parameter values, servers SHOULD compare the header value and the body value numerically rather than as strings (e.g., `42.0` and `42` are considered equal).

**Case Sensitivity**: Header names (called "field names" in [RFC 9110](https://datatracker.ietf.org/doc/html/rfc9110#name-field-names)) are case-insensitive. Clients and servers MUST use case-insensitive comparisons for header names.

#### Example: tools/call Request

```http theme={null}
POST /mcp HTTP/1.1
Content-Type: application/json
Mcp-Session-Id: 1f3a4b5c-6d7e-8f9a-0b1c-2d3e4f5a6b7c
Mcp-Method: tools/call
Mcp-Name: get_weather

{
  "jsonrpc": "2.0",
  "id": 1,
  "method": "tools/call",
  "params": {
    "name": "get_weather",
    "arguments": {
      "location": "Seattle, WA"
    }
  }
}
```

#### Example: resources/read Request

```http theme={null}
POST /mcp HTTP/1.1
Content-Type: application/json
Mcp-Session-Id: 1f3a4b5c-6d7e-8f9a-0b1c-2d3e4f5a6b7c
Mcp-Method: resources/read
Mcp-Name: file:///projects/myapp/config.json

{
  "jsonrpc": "2.0",
  "id": 2,
  "method": "resources/read",
  "params": {
    "uri": "file:///projects/myapp/config.json"
  }
}
```

#### Example: prompts/get Request

```http theme={null}
POST /mcp HTTP/1.1
Content-Type: application/json
Mcp-Session-Id: 1f3a4b5c-6d7e-8f9a-0b1c-2d3e4f5a6b7c
Mcp-Method: prompts/get
Mcp-Name: code_review

{
  "jsonrpc": "2.0",
  "id": 3,
  "method": "prompts/get",
  "params": {
    "name": "code_review",
    "arguments": {
      "language": "python"
    }
  }
}
```

#### Example: Other Request Methods

For requests that don't involve tools, resources, or prompts, only the `Mcp-Method` header is required:

```http theme={null}
POST /mcp HTTP/1.1
Content-Type: application/json
Mcp-Method: initialize

{
  "jsonrpc": "2.0",
  "id": 4,
  "method": "initialize",
  "params": {
    "protocolVersion": "2025-06-18",
    "capabilities": {},
    "clientInfo": {
      "name": "ExampleClient",
      "version": "1.0.0"
    }
  }
}
```

#### Example: Notification

Notifications also require the `Mcp-Method` header:

```http theme={null}
POST /mcp HTTP/1.1
Content-Type: application/json
Mcp-Session-Id: 1f3a4b5c-6d7e-8f9a-0b1c-2d3e4f5a6b7c
Mcp-Method: notifications/initialized

{
  "jsonrpc": "2.0",
  "method": "notifications/initialized"
}
```

### Custom Headers from Tool Parameters

MCP servers MAY designate specific tool parameters to be mirrored into HTTP headers using an `x-mcp-header` extension property in the parameter's schema within the tool's `inputSchema`.

**Client Requirement**: While the use of `x-mcp-header` is optional for servers, clients MUST support this feature. When a server's tool definition includes `x-mcp-header` annotations, conforming clients MUST mirror the designated parameter values into HTTP headers as specified in this document.

#### Schema Extension

The `x-mcp-header` property specifies the name portion used to construct the header name `Mcp-Param-{name}`.

**Constraints on `x-mcp-header` values**:

* MUST NOT be empty
* MUST match HTTP field-name token syntax (`1*tchar`, [RFC 9110 Section 5.1](https://datatracker.ietf.org/doc/html/rfc9110#section-5.1))
* MUST NOT contain control characters, including carriage return (CR, `\r`) or line feed (LF, `\n`)
* MUST be case-insensitively unique among all `x-mcp-header` values in the `inputSchema`
* MUST only be applied to parameters with primitive types (integer, string, boolean). Parameters with type `number` are not permitted. Integer values MUST be within the safe range for JavaScript (−2^53+1 to 2^53−1)
* MAY be applied to properties at any nesting depth within the `inputSchema`, not only top-level properties

Clients using the Streamable HTTP transport MUST reject tool definitions where any `x-mcp-header` value violates these constraints. Rejection means the client MUST exclude the invalid tool from the result of `tools/list`. Clients SHOULD log a warning when rejecting a tool definition, including the tool name and the reason for rejection. This behavior ensures that a single malformed tool definition does not prevent other valid tools from being used. Clients using other transports (e.g., stdio) MAY ignore `x-mcp-header` annotations entirely.

**Example Tool Definition**:

```json theme={null}
{
  "name": "execute_sql",
  "description": "Execute SQL on Google Cloud Spanner",
  "inputSchema": {
    "type": "object",
    "properties": {
      "region": {
        "type": "string",
        "description": "The region to execute the query in",
        "x-mcp-header": "Region"
      },
      "query": {
        "type": "string",
        "description": "The SQL query to execute"
      }
    },
    "required": ["region", "query"]
  }
}
```

#### Example: Geo-Distributed Database

Consider a server exposing an `execute_sql` tool for Google Cloud Spanner, which requires a `region` parameter.

**Tool Definition**:

```json theme={null}
{
  "name": "execute_sql",
  "description": "Execute SQL on Google Cloud Spanner",
  "inputSchema": {
    "type": "object",
    "properties": {
      "region": {
        "type": "string",
        "description": "The region to execute the query in",
        "x-mcp-header": "Region"
      },
      "query": {
        "type": "string",
        "description": "The SQL query to execute"
      }
    },
    "required": ["region", "query"]
  }
}
```

**Scenario**: A client requests to execute SQL in `us-west1`.

**Current Friction**: The global load balancer receives the request but must terminate TLS and parse the entire JSON body to find `"region": "us-west1"` before it knows whether to route the packet to the Oregon or Belgium cluster.

**With This Proposal**: The client detects the `x-mcp-header` annotation and automatically adds the header `Mcp-Param-Region: us-west1` to the HTTP request. The load balancer can now route based on the header without parsing the body.

**Request**:

```http theme={null}
POST /mcp HTTP/1.1
Content-Type: application/json
Mcp-Session-Id: 1f3a4b5c-6d7e-8f9a-0b1c-2d3e4f5a6b7c
Mcp-Method: tools/call
Mcp-Name: execute_sql
Mcp-Param-Region: us-west1

{
  "jsonrpc": "2.0",
  "id": 1,
  "method": "tools/call",
  "params": {
    "name": "execute_sql",
    "arguments": {
      "region": "us-west1",
      "query": "SELECT * FROM users"
    }
  }
}
```

#### Example: Multi-Tenant SaaS Application

A SaaS platform exposes tools that operate on different customer tenants. By exposing the tenant ID in a header, the platform can route requests to tenant-specific infrastructure.

**Tool Definition**:

```json theme={null}
{
  "name": "query_analytics",
  "description": "Query analytics data for a tenant",
  "inputSchema": {
    "type": "object",
    "properties": {
      "tenant_id": {
        "type": "string",
        "description": "The tenant identifier",
        "x-mcp-header": "TenantId"
      },
      "metric": {
        "type": "string",
        "description": "The metric to query"
      },
      "start_date": {
        "type": "string",
        "description": "Start date for the query range"
      },
      "end_date": {
        "type": "string",
        "description": "End date for the query range"
      }
    },
    "required": ["tenant_id", "metric", "start_date", "end_date"]
  }
}
```

**Request**:

```http theme={null}
POST /mcp HTTP/1.1
Content-Type: application/json
Mcp-Session-Id: 1f3a4b5c-6d7e-8f9a-0b1c-2d3e4f5a6b7c
Mcp-Method: tools/call
Mcp-Name: query_analytics
Mcp-Param-TenantId: acme-corp

{
  "jsonrpc": "2.0",
  "id": 5,
  "method": "tools/call",
  "params": {
    "name": "query_analytics",
    "arguments": {
      "tenant_id": "acme-corp",
      "metric": "page_views",
      "start_date": "2026-01-01",
      "end_date": "2026-01-31"
    }
  }
}
```

#### Example: Priority-Based Request Handling

A server can expose a priority parameter to allow infrastructure to prioritize certain requests.

**Tool Definition**:

```json theme={null}
{
  "name": "generate_report",
  "description": "Generate a complex report",
  "inputSchema": {
    "type": "object",
    "properties": {
      "report_type": {
        "type": "string",
        "description": "Type of report to generate"
      },
      "priority": {
        "type": "string",
        "description": "Request priority: low, normal, or high",
        "x-mcp-header": "Priority"
      }
    },
    "required": ["report_type"]
  }
}
```

**Request**:

```http theme={null}
POST /mcp HTTP/1.1
Content-Type: application/json
Mcp-Session-Id: 1f3a4b5c-6d7e-8f9a-0b1c-2d3e4f5a6b7c
Mcp-Method: tools/call
Mcp-Name: generate_report
Mcp-Param-Priority: high

{
  "jsonrpc": "2.0",
  "id": 6,
  "method": "tools/call",
  "params": {
    "name": "generate_report",
    "arguments": {
      "report_type": "quarterly_summary",
      "priority": "high"
    }
  }
}
```

### Header Processing

#### Value Encoding

Clients MUST encode parameter values before including them in HTTP headers to ensure safe transmission and prevent injection attacks.

**Character Restrictions**

Per [RFC 9110](https://datatracker.ietf.org/doc/html/rfc9110#name-field-values), HTTP header field values must consist of visible ASCII characters (0x21-0x7E), space (0x20), and horizontal tab (0x09). The following characters are explicitly prohibited:

* Carriage return (`\r`, 0x0D)
* Line feed (`\n`, 0x0A)
* Null character (`\0`, 0x00)
* Any character outside the ASCII range (> 0x7F)

**Whitespace Handling**

HTTP parsers typically trim leading and trailing whitespace from header values. To preserve leading and trailing spaces in parameter values, clients MUST use Base64 encoding when the value:

* Starts with a space (0x20) or horizontal tab (0x09)
* Ends with a space (0x20) or horizontal tab (0x09)

**Encoding Rules**

Clients MUST apply the following encoding rules in order:

1. **Type conversion**: Convert the parameter value to its string representation:
   * `string`: Use the value as-is
   * `integer`: Convert to decimal string representation (e.g., `42`, `-7`)
   * `boolean`: Convert to lowercase `"true"` or `"false"`

2. **Whitespace check**: If the string starts or ends with whitespace (space or tab):
   * Apply Base64 encoding (see below)

3. **ASCII validation**: Check if the string contains only valid ASCII characters (0x20-0x7E):
   * If valid, proceed to step 4
   * If invalid (contains non-ASCII characters), apply Base64 encoding (see below)

4. **Control character check**: If the string contains any control characters (0x00-0x1F or 0x7F):
   * Apply Base64 encoding (see below)

**Base64 Encoding for Unsafe Values**

When a value cannot be safely represented as a plain ASCII header value, clients MUST use Base64 encoding of the UTF-8 representation of the value with the following format:

```text theme={null}
Mcp-Param-{Name}: =?base64?{Base64EncodedValue}?=
```

The prefix `=?base64?` and suffix `?=` indicate that the value is Base64-encoded. These markers are case-sensitive and MUST appear exactly as shown (lowercase). Servers and intermediaries that need to inspect these values MUST decode them accordingly.

To avoid ambiguity, clients MUST also Base64-encode any plain-ASCII value that matches the sentinel pattern (i.e., starts with `=?base64?` and ends with `?=`).

**Examples**:

| Original Value | Reason | Encoded Header Value |
| - | - | - |
| `"us-west1"` | Plain ASCII | `Mcp-Param-Region: us-west1` |
| `"Hello, 世界"` | Contains non-ASCII | `Mcp-Param-Greeting: =?base64?SGVsbG8sIOS4lueVjA==?=` |
| `" padded "` | Leading/trailing spaces | `Mcp-Param-Text: =?base64?IHBhZGRlZCA=?=` |
| `"line1\nline2"` | Contains newline | `Mcp-Param-Text: =?base64?bGluZTEKbGluZTI=?=` |
| `"=?base64?literal?="` | Matches sentinel pattern | `Mcp-Param-Val: =?base64?PT9iYXNlNjQ/bGl0ZXJhbD89?=` |

#### Client Behavior

When constructing a `tools/call` request via HTTP transport, the client MUST:

1. Extract the values for any standard headers from the request body (e.g., `method`, `params.name`, `params.uri`)
2. Append the `Mcp-Method` header and, if applicable, `Mcp-Name` header to the request
3. Inspect the tool's `inputSchema` for properties marked with `x-mcp-header` and extract the value for each parameter
4. Encode the values according to the rules in [Value Encoding](#value-encoding)
5. Append a `Mcp-Param-{Name}: {Value}` header to the request:

> **Implementation Note**: Clients MUST construct `Mcp-Param-*` headers using the most recently obtained `inputSchema` for the tool. A client that has never obtained the tool's `inputSchema` SHOULD send the request without `Mcp-Param-*` headers. If the server rejects the request because required `Mcp-Param-*` headers are missing or do not match the body, the client SHOULD call `tools/list` to obtain the current `inputSchema`, then retry the original request with the appropriate headers. Clients MAY pre-load tool definitions via other means (e.g., from a previous session or configuration) to enable header emission without a prior `tools/list` call.

#### Server Behavior

When receiving a request, the server MUST reject requests with `Mcp-Param-{Name}` headers that contain invalid characters (see "Character Restrictions" in the [Value Encoding](#value-encoding) section).

Any server that processes the message body (not simply forwarding it) MUST validate that encoded header values, after decoding if Base64-encoded, match the corresponding values in the request body. Servers MUST reject requests with a `400 Bad Request` HTTP status if any validation fails.

**Error Code**

When rejecting a request due to header validation failure, servers MUST return a JSON-RPC error response with the following error code:

| Code | Name | Description |
| - | - | - |
| `-32001` | `HeaderMismatch` | The HTTP headers do not match the corresponding values in the request body, or required headers are missing/malformed. |

This error code is in the JSON-RPC implementation-defined server error range (`-32000` to `-32099`).

**Error Response Format**:

```json theme={null}
{
  "jsonrpc": "2.0",
  "id": 1,
  "error": {
    "code": -32001,
    "message": "Header mismatch: Mcp-Name header value 'foo' does not match body value 'bar'"
  }
}
```

**Validation Failure Conditions**:

* A required standard header (`Mcp-Method`, `Mcp-Name`, etc.) is missing
* A header value does not match the request body value
* A Base64-encoded value cannot be decoded
* A header value contains invalid characters

> **Note**: Intermediaries MUST return an appropriate HTTP error status (e.g., `400 Bad Request`) for validation failures but are not required to return a JSON-RPC error response.

> **Note**: Intermediaries that enforce policy based on mirrored headers (e.g., routing or rate-limiting by tenant) SHOULD verify that the `MCP-Protocol-Version` header indicates a version that requires header–body validation. If the version is older or the header is absent, the intermediary SHOULD reject the request rather than trusting unvalidated header values.

**Custom Header Handling**:

Custom headers (those defined via `x-mcp-header`) follow the same validation rules as standard headers:

| Scenario | Client Behavior | Server Behavior |
| - | - | - |
| Parameter value provided | Client MUST include the header | Server MUST validate header matches body |
| Parameter value is `null` | Client MUST omit the header | Server MUST NOT expect the header |
| Parameter not in arguments | Client MUST omit the header | Server MUST NOT expect the header |
| Client omits header but value is in body | Non-conforming client | Server MUST reject the request |

When rejecting requests due to missing or invalid custom headers, the server MUST return HTTP status `400 Bad Request` with JSON-RPC error code `-32001` (`HeaderMismatch`).

## Rationale

### Headers vs Path

This proposal mirrors request data into headers rather than encoding it in the URL path.

**Advantages of Headers**:

1. **Simplicity**: All widely-used network load balancers support routing based on HTTP headers
2. **Multi-version support**: Easier to support multiple MCP versions in clients and servers
3. **Compatibility**: Headers work with the existing Streamable HTTP transport design without changing the endpoint structure
4. **Unlimited values**: Header values can contain characters that would require encoding in URLs (e.g., `/`, `?`, `#`)
5. **No URL length limits**: Very long values can be transmitted without hitting URL length restrictions

**Advantages of Path-based Routing**:

1. **Framework simplicity**: Many web frameworks (Flask, Express, Django, Rails) have built-in support for path-based routing with minimal configuration
2. **Logging**: URL paths are typically logged by default, making debugging easier

**Trade-offs and Framework Considerations**:

| Framework | Header-based Routing | Path-based Routing |
| - | - | - |
| Flask (Python) | Requires middleware or decorators to extract headers before routing | Native support via `@app.route('/mcp/<method>')` |
| Express (Node.js) | Easy via `req.headers` but requires custom routing logic | Native support via `app.post('/mcp/:method')` |
| Django (Python) | Requires custom middleware | Native URL patterns |
| Go (net/http) | Easy via `r.Header.Get()` | Native via path patterns |
| ASP.NET Core | Easy via `[FromHeader]` attribute | Native via route templates |

For frameworks like Flask that strongly favor path-based routing, implementing header-based routing requires additional code:

```python theme={null}
# Flask example: Header-based routing requires manual dispatch
@app.route('/mcp', methods=['POST'])
def mcp_handler():
    method = request.headers.get('Mcp-Method')
    if method == 'tools/call':
        return handle_tools_call(request)
    elif method == 'resources/read':
        return handle_resources_read(request)
    # ... etc
```

Despite this additional complexity in some frameworks, header-based routing was chosen because:

1. **Backwards Compatibility** introducing path based routing would require all existing MCP Servers to take a major update, and potentially support two sets of endpoints to support multiple versions. Even if the SDKs can paper over this additional operational concerns like testing, metrics, etc would need to happen. Header based routing requires minimal client side changes. And clients which don't opt in will still function correctly.

2. **Infrastructure benefits outweigh framework complexity**: The primary goal is enabling network infrastructure (load balancers, proxies, WAFs) to route and process requests without body parsing. This benefit applies regardless of the server framework.

### Infrastructure Support

HTTP header-based routing and processing is supported by:

* **Load Balancers**: All major load balancers (HAProxy, NGINX, Cloudflare, F5, Envoy/Istio)
* **Rate Limiting**: 9 of 11 popular rate-limiting solutions
* **Authorization**: Kong, Tyk, AWS API Gateway, Google Cloud Apigee, Azure API Gateway, NGINX, Apache APISIX, Istio/Envoy
* **Web Application Firewalls**: Cloudflare WAF, AWS WAF, Azure WAF, F5 Advanced WAF, FortiWeb, Imperva WAF, Barracuda WAF, ModSecurity, Akamai, Wallarm
* **Observability**: Most observability solutions can extract data from HTTP headers

### Explicit Header Names in x-mcp-header

The design uses an explicit name value in `x-mcp-header` rather than deriving the header name from the parameter name because:

1. **Case sensitivity mismatch**: Header names are case-insensitive, but JSON Schema property names are case-sensitive
2. **Character set constraints**: Header names are limited to ASCII characters, but tool parameter names may contain arbitrary Unicode
3. **Simplicity**: No complex scheme needed for constructing header names from nested properties

### Placement Within JSON Schema

The `x-mcp-header` extension is placed directly within the JSON Schema of the property to be mirrored, rather than in a separate metadata field outside the schema. This design choice offers several advantages:

1. **Co-location**: The header mapping is defined alongside the property it affects, making it immediately clear which parameter will be mirrored. Developers don't need to cross-reference between the schema and a separate metadata structure.

2. **Established pattern**: JSON Schema explicitly supports extension keywords (properties starting with `x-`), and this pattern is widely used in ecosystems like OpenAPI. Tool authors and SDK developers are already familiar with this approach.

3. **Schema composability**: When schemas are composed, extended, or referenced using `$ref`, the `x-mcp-header` annotation travels with the property definition. A separate metadata structure would require complex synchronization logic to maintain consistency.

4. **Tooling compatibility**: Existing JSON Schema validators ignore unknown keywords by default, so adding `x-mcp-header` doesn't break existing schema validation. Tools that don't understand this extension simply skip it.

5. **Reduced complexity**: A separate metadata structure would require defining a mapping mechanism (e.g., JSON Pointer or property paths) to associate headers with properties, adding implementation complexity and potential for errors.

### Scope: Tools Only

The `x-mcp-header` mechanism currently applies only to `tools/call` requests because tools are the only MCP primitive with an `inputSchema` that supports JSON Schema extension keywords. Resources and prompts lack an equivalent schema structure: `resources/read` takes only a `uri` (already exposed via `Mcp-Name`), and `prompts/get` defines arguments as a simple `{name, description, required}` array without JSON Schema extensibility. Generalizing custom header mapping to these primitives would require adding `inputSchema`-style definitions to resources and prompts, which is a larger specification change. This is noted as a potential future extension.

### No Specification-Level Header Size Limit

This specification intentionally does not define limits on individual header value length, total MCP header size, or number of custom headers. Headers are solely an HTTP concept, and HTTP itself ([RFC 9110](https://datatracker.ietf.org/doc/html/rfc9110)) does not specify header size limits. Common HTTP infrastructure imposes its own limits — ranging from 4–8 KB on some servers (e.g., Apache at \~8190 bytes) to 128 KB on others (e.g., Cloudflare) — but the appropriate limit depends on the deployment environment, which only the service operator can determine.

Defining a specification-level limit (such as "omit headers exceeding 8192 bytes") would introduce problems:

1. **Arbitrary threshold**: Any chosen value would be too low for some deployments and irrelevant for others. The "right" limit varies by infrastructure.
2. **Counterproductive omission**: If a client omits a header because it exceeds a spec-defined limit, servers and intermediaries that rely on that header for routing must either parse the body or reject the request — undermining the core purpose of exposing values in headers.
3. **Unnecessary SDK burden**: SDK maintainers would need to implement and test limit-checking logic for a constraint that rarely applies in practice.
4. **Redundant with HTTP**: Servers and intermediaries already reject oversized headers using standard HTTP status codes (`413 Request Entity Too Large`, `431 Request Header Fields Too Large`), which clients must handle regardless.

> **Note to implementers**: Servers, intermediaries, and clients MAY independently impose limits on individual header size, total MCP header size, or number of custom headers as appropriate for their deployment environment. Servers SHOULD document any limits they impose. Clients SHOULD gracefully handle `413 Request Entity Too Large` or `431 Request Header Fields Too Large` responses. Tool authors SHOULD limit `x-mcp-header` annotations to parameters that provide clear infrastructure benefits.

### Encoding Approach for Unsafe Values

Four approaches were considered for encoding parameter values that cannot be safely represented as plain ASCII header values (non-ASCII characters, leading/trailing whitespace, control characters):

1. **Sentinel wrapping (chosen approach)**: Use the `=?base64?{value}?=` prefix/suffix within the same `Mcp-Param-{Name}` header to signal Base64-encoded values.

2. **Separate header name**: Use a distinct header name for encoded values, e.g. `Mcp-ParamEncoded-{Name}`, so the encoding is indicated by the header name rather than the value format.

3. **Implicit encoding**: Let the parser infer encoding from the tool schema, e.g. via a `"x-mcp-header-encoding": "base64"` annotation in the tool definition.

4. **Always encode**: Base64-encode every `Mcp-Param-{Name}` value unconditionally.

| Approach | Pros | Cons |
| - | - | - |
| Sentinel wrapping | Single header name per parameter; common case (plain ASCII) is human-readable; intermediaries can route on plain values without decoding | In-band signaling can theoretically collide with literal values; every reader must check for the prefix |
| Separate header name | No in-band ambiguity; encoding is self-documenting from the header name | Doubles the header namespace; every intermediary must check two header names per parameter; needs a conflict rule if both are present |
| Implicit encoding | Simplest wire format; no sentinels or extra headers | Intermediaries need access to the tool schema to know whether to decode — defeats the purpose of exposing values in headers; static per-parameter decision doesn't handle the mixed case well |
| Always encode | Simplest rules; no conditional logic or ambiguity | Plain ASCII values become unreadable; intermediaries must decode Base64 to inspect any value, significantly undermining the core motivation of this SEP |

**Conclusion**: The sentinel wrapping approach provides the best trade-off. The primary use case for custom headers is enabling intermediaries to route and filter on simple, readable values like region names and tenant IDs — these are invariably plain ASCII and never trigger Base64 encoding. Option 4 makes all values opaque to intermediaries. Option 3 leaves intermediaries unable to distinguish encoded from literal values without access to the tool schema. Option 2 eliminates in-band ambiguity but doubles the header namespace, requiring intermediaries to check two possible header names per parameter and adding a conflict rule when both are present. The theoretical collision risk of the sentinel in Option 1 is negligible since `=?base64?...?=` is an unlikely literal parameter value in practice.

## Backward Compatibility

### Standard Headers

Existing clients and SDKs will be required to include the standard headers when using the new MCP version. This is a minor addition since clients already include headers like `Mcp-Protocol-Version`, adding only one or two new headers per message.

Servers implementing the new version MUST reject requests missing required headers. Servers MAY support older clients by accepting requests without headers when negotiating an older protocol version.

### Custom Headers from Tool Parameters

The `x-mcp-header` extension is optional for servers. Existing tools without this property continue to work unchanged. However, clients implementing the MCP version that includes this specification MUST support the feature. Older clients that do not support `x-mcp-header` will still function but will not provide the header-based routing benefits that servers may depend on.

## Security Implications

### Header Injection

Header injection attacks occur when malicious values containing control characters (especially `\r\n`) are included in headers, potentially allowing attackers to inject additional headers or terminate the header section early.

Clients MUST follow the [Value Encoding](#value-encoding) rules defined in this specification. These rules ensure that:

* Control characters are never included in header values
* Non-ASCII values are safely encoded using Base64
* Values exceeding safe length limits are omitted

### Header Spoofing

Servers MUST validate that header values match the corresponding values in the request body. This prevents clients from sending mismatched headers to manipulate routing while executing different operations.

For example, a malicious client could attempt to:

* Route a request to a less-secured region while executing operations intended for a high-security region
* Bypass rate limits by spoofing tenant identifiers
* Evade security policies by misrepresenting the operation being performed

### Information Disclosure

Tool parameter values designated for headers will be visible to network intermediaries (load balancers, proxies, logging systems). Server developers:

* SHOULD NOT mark sensitive parameters (passwords, API keys, tokens, PII) with `x-mcp-header`
* SHOULD document which parameters are exposed as headers
* SHOULD consider that Base64 encoding provides no confidentiality—it is merely an encoding, not encryption

### Trusting Header Values

Header values originate from tool call arguments, which may be influenced by an LLM or a malicious client. Intermediaries and servers MUST NOT treat these values as trusted input for security-sensitive decisions. In particular:

* Header values that imply access to specific resources (e.g., tenant IDs, region names) MUST be independently verified against the authenticated user's permissions before granting access to those resources.
* Header values MUST NOT be used as the sole basis for granting elevated privileges without server-side enforcement of rate limits and quotas.
* Deployments SHOULD reject requests with oversized or excessive headers early in the pipeline — before performing Base64 decoding or body parsing — to mitigate denial-of-service risks from crafted payloads.

## Conformance Test Cases

This section defines edge cases that conformance tests MUST cover to ensure interoperability between implementations.

### Standard Header Edge Cases

#### Case Sensitivity

| Test Case | Input | Expected Behavior |
| - | - | - |
| Header name case variation | `mcp-method: tools/call` | Server MUST accept (header names are case-insensitive) |
| Header name mixed case | `MCP-METHOD: tools/call` | Server MUST accept |
| Method value case | `Mcp-Method: TOOLS/CALL` | Server MUST reject (method values are case-sensitive) |

#### Header/Body Mismatch

| Test Case | Header Value | Body Value | Expected Behavior |
| - | - | - | - |
| Method mismatch | `Mcp-Method: tools/call` | `"method": "prompts/get"` | Server MUST reject with 400 and error code `-32001` |
| Tool name mismatch | `Mcp-Name: foo` | `"params": {"name": "bar"}` | Server MUST reject with 400 and error code `-32001` |
| Missing required header | (no `Mcp-Method`) | Valid body | Server MUST reject with 400 and error code `-32001` |
| Extra whitespace in header | `Mcp-Name:  foo ` | `"params": {"name": "foo"}` | Server MUST accept (trim whitespace per HTTP spec) |

#### Special Characters in Values

| Test Case | Value | Expected Behavior |
| - | - | - |
| Tool name with hyphen | `my-tool-name` | Client sends as-is; server accepts |
| Tool name with underscore | `my_tool_name` | Client sends as-is; server accepts |
| Resource URI with special chars | `file:///path/to/file%20name.txt` | Client sends as-is; server accepts |
| Resource URI with query string | `https://example.com/resource?id=123` | Client sends as-is; server accepts |

### Custom Header Edge Cases

#### x-mcp-header Name Conflicts

| Test Case | Schema | Expected Behavior |
| - | - | - |
| Duplicate header names (same case) | Two properties with `"x-mcp-header": "Region"` | Client MUST reject tool definition |
| Duplicate header names (different case) | `"x-mcp-header": "Region"` and `"x-mcp-header": "REGION"` | Client MUST reject tool definition (case-insensitive uniqueness) |
| Header name matches standard header | `"x-mcp-header": "Method"` | Allowed (produces `Mcp-Param-Method`, not `Mcp-Method`) |
| Empty header name | `"x-mcp-header": ""` | Client MUST reject tool definition |

#### Invalid x-mcp-header Values

| Test Case | x-mcp-header Value | Expected Behavior |
| - | - | - |
| Contains space | `"x-mcp-header": "My Region"` | Client MUST reject tool definition |
| Contains colon | `"x-mcp-header": "Region:Primary"` | Client MUST reject tool definition |
| Contains non-ASCII | `"x-mcp-header": "Région"` | Client MUST reject tool definition |
| Contains control character | `"x-mcp-header": "Region\t1"` | Client MUST reject tool definition |

#### Value Encoding Edge Cases

| Test Case | Parameter Value | Expected Header Value |
| - | - | - |
| Plain ASCII string | `"us-west1"` | `Mcp-Param-Region: us-west1` |
| String with leading space | `" us-west1"` | `Mcp-Param-Region: =?base64?IHVzLXdlc3Qx?=` |
| String with trailing space | `"us-west1 "` | `Mcp-Param-Region: =?base64?dXMtd2VzdDEg?=` |
| String with leading/trailing spaces | `" us-west1 "` | `Mcp-Param-Region: =?base64?IHVzLXdlc3QxIA==?=` |
| String with internal spaces only | `"us west 1"` | `Mcp-Param-Region: us west 1` |
| Boolean true | `true` | `Mcp-Param-Flag: true` |
| Boolean false | `false` | `Mcp-Param-Flag: false` |
| Integer | `42` | `Mcp-Param-Count: 42` |
| Floating point | `3.14159` | `Mcp-Param-Value: 3.14159` |
| Non-ASCII characters | `"日本語"` | `Mcp-Param-Text: =?base64?5pel5pys6Kqe?=` |
| String with newline | `"line1\nline2"` | `Mcp-Param-Text: =?base64?bGluZTEKbGluZTI=?=` |
| String with carriage return | `"line1\r\nline2"` | `Mcp-Param-Text: =?base64?bGluZTENCmxpbmUy?=` |
| String with leading tab | `"\tindented"` | `Mcp-Param-Text: =?base64?CWluZGVudGVk?=` |
| Empty string | `""` | `Mcp-Param-Name: ` (empty value) |

#### Type Restriction Violations

| Test Case | Property Type | x-mcp-header Present | Expected Behavior |
| - | - | - | - |
| Array type | `"type": "array"` | Yes | Server MUST reject tool definition |
| Object type | `"type": "object"` | Yes | Server MUST reject tool definition |
| Null type | `"type": "null"` | Yes | Server MUST reject tool definition |
| Nested property | Property inside object | Yes | Server MUST reject tool definition |

### Server Validation Edge Cases

#### Base64 Decoding

| Test Case | Header Value | Expected Behavior |
| - | - | - |
| Valid Base64 | `=?base64?SGVsbG8=?=` | Server decodes to `"Hello"` and validates |
| Invalid Base64 padding | `=?base64?SGVsbG8?=` | Server MUST reject with 400 and error code `-32001`; Intermediary MAY reject with 400 status code |
| Invalid Base64 characters | `=?base64?SGVs!!!bG8=?=` | Server MUST reject with 400 and error code `-32001`; Intermediary MAY reject with 400 status code |
| Missing prefix | `SGVsbG8=` | Server treats as literal value, not Base64 |
| Missing suffix | `=?base64?SGVsbG8=` | Server treats as literal value, not Base64 |
| Non-lowercase prefix | `=?BASE64?SGVsbG8=?=` | Server treats as literal value, not Base64 |

#### Null and Missing Values

| Test Case | Scenario | Expected Behavior |
| - | - | - |
| Parameter with x-mcp-header is null | `"region": null` | Client MUST omit header |
| Parameter with x-mcp-header is missing | Parameter not in arguments | Client MUST omit header |
| Optional parameter present | Optional parameter provided | Client MUST include header |

#### Missing Custom Header with Value in Body

| Test Case | Header Present | Body Value | Expected Behavior |
| - | - | - | - |
| Standard header omitted, value in body | No `Mcp-Name` | `"params": {"name": "foo"}` | Server MUST reject with 400 and error code `-32001`; Intermediary MAY reject with 400 status code |
| Custom header omitted, value in body | No `Mcp-Param-Region` | `"region": "us-west1"` | Server MUST reject with 400 and error code `-32001`; Intermediary MAY reject with 400 status code |

## Reference Implementation

*To be provided before this SEP reaches Final status.*

Implementation requirements:

* **Server SDKs**: Provide a mechanism (attribute/decorator) for marking parameters with `x-mcp-header`
* **Client SDKs**: Implement the client behavior for extracting and encoding header values
* **Validation**: Both sides must validate header/body consistency

## Changes since SEP became Final

This SEP is preserved as a historical record of what was accepted. The list below tracks changes made to the specification after this SEP reached Final status. Refer to the current [specification](https://modelcontextprotocol.io/specification) for the authoritative, up-to-date requirements.

* **`HeaderMismatch` error code reassigned from `-32001` to `-32020`.** This SEP originally assigned `HeaderMismatch` to `-32001`. The error-code allocation update in [#2907](https://github.com/modelcontextprotocol/modelcontextprotocol/pull/2907) reassigned `HeaderMismatch` to `-32020`. All references to `-32001` above should be read as `-32020` when implementing against the current specification.