# SEP-2260: Require Server requests to be associated with a Client request.
Source: https://modelcontextprotocol.io/seps/2260-Require-Server-requests-to-be-associated-with-Client-requests

Require Server requests to be associated with a Client request.

Final

Standards Track

> [!NOTE]
>
> This SEP has reached Final status and is preserved as a historical record of
> the design as accepted. Changes made to the protocol after finalization are
> not reflected here. Refer to the [current
> specification](/specification/latest) and its changelog for authoritative
> requirements.

| Field | Value |
| - | - |
| **SEP** | 2260 |
| **Title** | Require Server requests to be associated with a Client request. |
| **Status** | Final |
| **Type** | Standards Track |
| **Created** | 2026-02-16 |
| **Author(s)** | MCP Transports Working Group |
| **Sponsor** | [@CaitieM20](https://github.com/CaitieM20) - Caitie McCaffrey |
| **PR** | [#2260](https://github.com/modelcontextprotocol/modelcontextprotocol/pull/2260) |

***

## Abstract

This SEP clarifies that `roots/list`, `sampling/createMessage`, and
`elicitation/create` requests **MUST** be associated with an originating
client-to-server request (e.g., during `tools/call`, `resources/read`, or
`prompts/get` processing). Standalone server-initiated requests of these types
outside notifications **MUST NOT** be implemented.

Although not enforced in the current MCP Data Layer, logically these requests
**MUST** be associated with a valid client-to-server JSON-RPC Request Id.

The operational server-to-client **Ping** is excepted from this restriction.

## Motivation

### Current Specification

The current specification uses **SHOULD** language in the transport layer:

In context of responding to a POST Request in the Streamable HTTP transport [(2025-11-25/basic/transports.mdx:121-L123)](https://github.com/modelcontextprotocol/modelcontextprotocol/blob/2025-11-25/docs/specification/2025-11-25/basic/transports.mdx?plain=1#L121-L123):

> * "The server **MAY** send JSON-RPC *requests* and *notifications* before sending the JSON-RPC *response*. These messages **SHOULD** relate to the originating client *request*."

For the optional GET SSE Stream [(2025-11-25/basic/transports.mdx:146-L148)](https://github.com/modelcontextprotocol/modelcontextprotocol/blob/2025-11-25/docs/specification/2025-11-25/basic/transports.mdx?plain=1#L146C1-L148C32):

> * "The server **MAY** send JSON-RPC *requests* and *notifications* on the stream."
> * "These messages **SHOULD** be unrelated to any concurrently-running JSON-RPC *request* from the client."

Although the GET stream allows "unsolicited" requests, its use is entirely optional and cannot be relied upon by MCP Server authors.

### Design Intent

The design intent of MCP Server Requests is to operate reactively **nested within** other MCP operations:

* **Sampling** enables servers to request LLM assistance while processing a tool call, resource request, or prompt
* **Elicitation** enables servers to gather additional user input needed to complete an operation
* **List Roots** enables servers to identify shared storage locations

**Ping** has a special status as it is primarily intended as a keep-alive/health-check mechanism.

For Streamable HTTP Servers this enables SSE Streams to be maintained for extended periods if no Notifications or Requests are available to be sent. For client-to-server Requests they are associable. Future transport implementations will remove the need for dissociated Pings.

The current specification already describes this pattern:

> "Sampling in MCP allows servers to implement agentic behaviors, by enabling LLM calls to occur *nested* inside other MCP server features."

However, the normative requirements don't enforce this constraint.

### Simplification Benefits

Making this constraint explicit:

1. **Simplifies transport implementations** - Transports don't need to support arbitrary server-initiated request/response flows, which require a persistent connection from Server to Client; they only need request-scoped bidirectional communication
2. **Clarifies user experience** - Users understand that sampling/elicitation happens *because* they initiated an action, not spontaneously
3. **Reduces security surface** - Ensures client has context for what scope the additional requested information will be used for. This allows clients to make better informed decisions on whether to provide the requested info.
4. **Aligns with practice** - Based on a scan of GitHub all existing implementations already follow this pattern, except one repo owned by the SEP author with a contrived scenario.

## Specification Changes

### 1. Add Warning Blocks to Feature Documentation

**In `client/sampling.mdx` (after existing security warning):**

```markdown theme={null}
<Warning>

**Request Association Requirement**

Servers **MUST** send `sampling/createMessage` requests only in association with an originating client request (e.g., during `tools/call`, `resources/read`, or `prompts/get` processing).

Standalone server-initiated sampling on independent communication streams (unrelated to any client request) is not supported and **MUST NOT** be implemented. Future transport implementations are not required to support this pattern.

</Warning>
```

**In `client/elicitation.mdx` (after existing security warning):**

```markdown theme={null}
<Warning>

**Request Association Requirement**

Servers **MUST** send server-to-client requests (such as `roots/list`,
`sampling/createMessage`, or `elicitation/create`) only in association with an
originating client request (e.g., during `tools/call`, `resources/read`, or
`prompts/get` processing).

Standalone server-initiated requests of these types on independent
communication streams (unrelated to any client request) are not supported and
**MUST NOT** be implemented. Future transport implementations are not required
to support this pattern.

</Warning>
```

**In `client/roots.mdx` (in `User Interaction Model` section):**

```markdown theme={null}
<Warning>

Servers **MUST** send server-to-client requests (such as `roots/list`,
`sampling/createMessage`, or `elicitation/create`) only in association with an
originating client request (e.g., during `tools/call`, `resources/read`, or
`prompts/get` processing).

Standalone server-initiated requests of these types on independent
communication streams (unrelated to any client request) are not supported and
**MUST NOT** be implemented. Future transport implementations are not required
to support this pattern.

</Warning>
```

**In `basic/utilities/ping.mdx` (In `Overview` section):**

```markdown theme={null}
<Warning>

`ping` is an MCP-level liveness check and **MAY** be sent by either party at
any time on an established session/connection.

In Streamable HTTP, implementations **SHOULD** prefer transport-level SSE
keepalive mechanisms for idle-connection maintenance; `ping` remains available
for protocol-level responsiveness checks.

Request-association requirements for `roots/list`, `sampling/createMessage`,
and `elicitation/create` do not apply to `ping`.

</Warning>
```

### 2. Clarify Transport Layer Constraints

**In `basic/transports.mdx`, POST-initiated SSE streams (line \~121):**

```diff theme={null}
- The server **MAY** send JSON-RPC _requests_ and _notifications_ before sending the
- JSON-RPC _response_. These messages **SHOULD** relate to the originating client
- _request_.
+ The server **MAY** send JSON-RPC _requests_ and _notifications_ before sending the
+ JSON-RPC _response_. These messages **MUST** relate to the originating client
+ _request_.
```

**In `basic/transports.mdx`, GET-initiated standalone SSE streams (line \~147):**

```diff theme={null}
- The server **MAY** send JSON-RPC _requests_ and _notifications_ on the stream.
- These messages **SHOULD** be unrelated to any concurrently-running JSON-RPC
- _request_ from the client.
+ The server **MAY** send JSON-RPC _notifications_ and _pings_ on the stream.
+ These messages **SHOULD** be unrelated to any concurrently-running JSON-RPC
+ _request_ from the client, **except** that `roots/list`,
+ `sampling/createMessage`, and `elicitation/create` requests **MUST NOT** be
+ sent on standalone streams.
```

## Backward Compatibility

### Impact Assessment

This change is expected to have **minimal to no impact** on existing implementations:

1. **Common usage patterns are preserved** - Sampling/elicitation within tool execution, resource reading, and prompt handling remain fully supported
2. **No known implementations affected** - Research conducted on GitHub has shown only one implementation of this pattern. This singular implementation is owned by the SEP author.

### What's Disallowed

The following pattern, which was never explicitly documented or recommended, is now explicitly prohibited:

```python theme={null}
# ❌ PROHIBITED: Standalone server push
async def background_task():
    while True:
        await asyncio.sleep(60)
        # Try to initiate sampling without any client request context
        await session.create_message(...)  # NOT ALLOWED
```

### What Remains Supported

The canonical pattern remains fully supported:

```python theme={null}
# ✅ SUPPORTED: Sampling during tool execution
@mcp.tool()
async def analyze_data(data: str, ctx: Context) -> str:
    # Request LLM analysis while processing the tool call
    result = await ctx.session.create_message(
        messages=[SamplingMessage(role="user", content=...)]
    )
    return result.content.text
```

## Implementation Guidance

### For Server Implementers

**No changes required** if your server:

* Only uses server-to-client requests within tool handlers
* Only uses server-to-client requests within resource/prompt handlers
* Uses server-to-client requests synchronously as part of processing a client request

**Changes required** if your server:

* Attempts to initiate server-to-client requests on standalone HTTP GET streams
* Attempts to send server-to-client requests requests independent of client operations
* Has background tasks that try to invoke server-to-client requests

Alternative designs will need to be implemented for the "Changes Required" case.

Implementors performing unsolicited server-to-client requests (typically URL Elicitation) immediately following initialization are encouraged to lazily perform these requests within the scope of a client-to-server request that requires that information from the client.

### Timeout Considerations

When an MCP Server initiates a "nested" request inside a client request, the duration of the parent request extends to include the user's response time.

Implementers **MUST** ensure that:

1. Transport timeouts (e.g. HTTP Request Timeout) are sufficient to accommodate "Human-in-the-loop" delays, which may be unbounded.
2. Short timeouts enforced by infrastructure (e.g. Load Balancers) may result in
   connection termination before the user responds. For Streamable HTTP,
   transport-level SSE keepalive mechanisms **SHOULD** be used to keep
   connections alive and reset timers; `ping` requests **MAY** additionally be
   used for protocol-level responsiveness checks.

### For Client Implementers

**No changes required** - Clients should already handle sampling/elicitation requests in the context of their own outbound requests. Potential to simplify implementations if out-of-band is currently supported.

Clients receiving server-to-client requests with no associated outbound request **SHOULD** respond with a `-32602` (Invalid Params) error.

### For Transport Implementers

Future transport implementations can rely on the guarantee that:

* Sampling/elicitation requests only occur within the scope of a client-initiated request
* Transports don't need to support arbitrary server-initiated request/response flows on standalone channels
* Request correlation and lifecycle management is simplified

## Timeline

(This SEP intends to serve as a public notice of the change prior to future protocol versions that will not be compatible with this usage)

## Alternatives Considered

### 1. Soft Deprecation

Use **SHOULD NOT** language to discourage but not prohibit the pattern.

**Rejected because:** The behavior was never intentionally supported, and leaving it ambiguous prevents transport simplification.

### 2. Keep Current Ambiguity

Leave the existing **SHOULD** language unchanged.

**Rejected because:** This blocks future transport implementations and leaves implementers uncertain about whether the pattern is supported.

### 3. Create a Capability Flag

Add a `sampling.standalone` or similar capability for servers that want this behavior.

**Rejected because:** This adds complexity for a use case with no known demand, and contradicts the "nested" design principle.

## References

* Current sampling documentation: `/specification/draft/client/sampling.mdx`
* Current elicitation documentation: `/specification/draft/client/elicitation.mdx`
* Transport specification: `/specification/draft/basic/transports.mdx`
* User interaction model discussion in client concepts documentation