# SEP-2322: Multi Round-Trip Requests
Source: https://modelcontextprotocol.io/seps/2322-MRTR

Multi Round-Trip Requests

Final

Standards Track

> [!NOTE]
>
> This SEP has reached Final status and is preserved as a historical record of
> the design as accepted. Changes made to the protocol after finalization are
> not reflected here. Refer to the [current
> specification](/specification/latest) and its changelog for authoritative
> requirements.

| Field | Value |
| - | - |
| **SEP** | 2322 |
| **Title** | Multi Round-Trip Requests |
| **Status** | Final |
| **Type** | Standards Track |
| **Created** | 2026-02-03 |
| **Author(s)** | Mark D. Roth ([@markdroth](https://github.com/markdroth)), Caitie McCaffrey ([@CaitieM20](https://github.com/CaitieM20)), Gabriel Zimmerman ([@gjz22](https://github.com/gjz22)) |
| **Sponsor** | Caitie McCaffrey ([@CaitieM20](https://github.com/CaitieM20)) |
| **PR** | [#2322](https://github.com/modelcontextprotocol/modelcontextprotocol/pull/2322) |

***

## Abstract

This proposal specifies a simple way to handle server-initiated requests
in the context of a client-initiated request (e.g., an elicitation
request in the context of a tool call) without requiring a shared
storage layer shared across server instances or statefulness in
load balancing, which will significantly reduce the cost of operating
MCP servers at scale in the common case. It also reduces the HTTP
transport's dependence on SSE streams, which cause problems in a lot of
environments that cannot support long-lived connections.

This proposed way of handling server-initiated requests will replace the current approach of sending server-initiated requests. This is a breaking change.

This SEP also specifies the subset of client requests that a server can
send a server-initiated request on. This is a reduced scope compared to the current spec and is also a breaking change.

Making a breaking change here is necessary since adoption of server-initiated request features like Elicitation, Sampling and ListRoots is very low or blocked for many Remote MCP servers or Server Hosted Clients due to the operational complextity of supporting the SSE streams and server-side state.

## Motivation

Note: This SEP is intended to provide a generic mechanism for handling
any server-initiated request in the context of any client-initiated
request. For clarity, throughout this document, we will specifically
discuss tool calls as a proxy for any client-initiated request, but it
should be read as applying equally to (e.g.) resource or prompt
requests; similarly, we will discuss elicitation requests as a proxy for
any server-initiated request, but it should be read as applying equally
to (e.g.) sampling requests.

We start with the observation that there are two types of MCP tools:

1. **Ephemeral**: No state is accumulated on the server side.
   * If server needs more info to process the tool call, it can start from
     scratch when it gets that additional info.
   * Examples: weather app, accessing email
2. **Persistent**: State is accumulated on the server side.
   * Server may generate a large amount of state before requesting more
     info from the client, and it may need to pick up that state to
     continue processing after it receives the info from the client.
   * Server may need to continue processing in the background while
     waiting for more info from the client, in which case server-side
     state is needed to track that ongoing processing.
   * Examples: accessing an agent, spinning up a VM and needing user
     interaction to manipulate the VM

The vast majority of MCP tools will be ephemeral, and it is extremely
common for tools to be deployed in a horizontally scaled, load balanced
service, so we need to optimize for this case.

Today, if a tool needs to send an elicitation request in order to make
progress, the workflow works like this:

1. Client sends tool call request. For this example, let's assume that
   the load balancers happen to send this request to server instance A.
2. Server A opens an SSE stream and sends the elicitation request on that
   stream.
3. Client sends the elicitation response as a separate request, for which
   the load balancers will choose a server instance completely
   independently of the one they chose in step 1. In this example,
   let's assume that the load balancers happen to send this request to
   server instance B.
4. Server A must somehow discover the elicitation response delivered to
   server B.
5. Server A then sends the tool call result on the SSE stream opened in
   step 2.

```mermaid theme={null}
sequenceDiagram
    participant C as Client
    participant LB as Load Balancer
    participant SA as Server Instance A
    participant SB as Server Instance B
    Note over C,SA: 1. Initial Request
    C->>LB: Tool Call (Start)
    LB->>SA: Route to Instance A
    activate SA
    SA-->>C: Elicitation Request (SSE Stream Open)
    Note right of SA: Server A holds memory,<br/>waiting for response...

    Note over C,SB: 2. User Responds
    C->>LB: Elicitation Result
    LB->>SB: Route to Instance B (Stateless LB)
    activate SB

    Note over SA,SB:  A is waiting, but  B has the data.
    Note over SA,SB: Requires Shared Storage to bridge this gap.

    deactivate SA
    deactivate SB
```

The difficult part here is step 4, which requires some sort of
statefulness on the server side. The main way to solve this problem
today is to have a storage layer shared across all server instances, so
that multiple server instances can match up the elicitation response
on one server instance with the original ongoing tool call on a
different server instance.

There are two main approaches that can be used to solve this problem today:

* **Persistent Storage Layer Shared Across Server Instances**: Servers can
  deploy and manage a persistent storage layer (e.g., PostgreSQL, Redis,
  DynamoDB), which allow multiple server instances to match up the
  elicitation response on one server instance with the original ongoing
  tool call on a different server instance. This approach has a number
  of drawbacks:
  * The persistent storage layer is **extremely expensive**, especially for
    ephemeral tools that may not already have such a layer (e.g., a weather
    tool).
  * The persistent storage layer imposes significant reliability concerns:
    it becomes a critical dependency and therefore a potential single
    point of failure. To avoid that, it must provide high availability,
    replication, and backup mechanisms.
  * The persistent storage layer becomes a bottleneck, limiting horizontal
    scalability. Geographic distribution requires either expensive
    global replication or sticky routing.
  * The persistent storage layer also imposes significant operational
    complexity. In horizontally scaled deployments, it requires
    distributed locking or consensus protocols. It also requires special
    garbage collection logic to determine when shared can be cleaned up,
    which requires careful trade-offs: cleaning up state too aggressively
    can reduce storage costs but limit how long users have to respond,
    whereas cleaning up less aggressively accommodates slow users but
    increases storage costs.
  * This approach requires special behavior in the tool implementation to
    integrate with the persistent storage layer. The MCP SDKs today do
    not have any special hooks for this sort of storage layer integration,
    which means that it's very hard to write in-line code via the SDKs.
* **Statefulness in Load Balancing**: With the use of cookies, it is
  possible for the load balancing layer to ensure that the elicitation
  request in step 3 is delivered to the same server instance that the
  original request was delivered to in step 1. This approach, while
  often cheaper than a persistent storage layer, has the following
  drawbacks:
  * It requires special configuration and behavior in the load
    balancers, which is often difficult to manage.
  * It breaks normal load balancing models, resulting in uneven load
    distribution, thus increasing the cost of running the service.
  * It requires special behavior in clients to propagate the cookies
    used for statefulness.
  * It requires the tool implementation to match up the elicitation
    request with the ongoing tool call. (The MCP SDKs have some code to
    handle this, but it's still a very strange pattern in the HTTP
    world.)
  * It is not fault tolerant. If the server instance goes down, all
    state is lost, and the tool call would need to start over from
    scratch. (This doesn't necessarily matter for ephemeral tools,
    but it is an issue for persistent tools.)

Also, both of these approaches rely on the use of an SSE stream, which
causes problems in environments that cannot support long-lived
connections. They also require an instance of the tool to stay in memory
in a particular server instance indefinitely. This is particularly
problematic for elicitation requests specifically, since the result may
not come from the user for an unbounded amount of time (e.g., it could
be days or months, or maybe even never).

The goal of this SEP is to propose a simpler way to handle the pattern
of server-initiated requests within the context of a client-initiated
request. Specifically, we need to make it cheaper to support this pattern
in the common case of an ephemeral tool in a horizontally scaled, load
balanced deployment. This means that we need a solution that does not
depend on an SSE stream and does not require either a persistent storage
layer or stateful load balancing, which in turn means that we need to
avoid dependencies between requests: servers must be able to process
each individual request using no information other than what is present
in that individual request.

Note that while the goal here is to optimize the common case of ephemeral
tools, we do want to continue to support persistent tools, which generally
already require a persistent storage layer.

## Specification

This SEP proposes a new mechanism for handling server requests in the
context of a client request. This new mechanism will have a slightly
different workflow for ephemeral tools and persistent tools, the latter
of which will leverage Tasks. However, both workflows will use the same
data structures.

### Schema Changes

First, we introduce the notion of `InputRequests`, which represents
a set of one or more server-initiated request to be sent to the client,
and `InputResponses`, which represents the client's responses to
those requests. Both requests and responses are stored in a map with
string keys. For `InputRequests`, the map values are server-initiated
requests (e.g., elicitation or sampling requests), whereas for `InputResponses`, the map values are the responses to those requests. Here's
how that would look in the typescript MCP schema:

```typescript theme={null}
export type InputRequest =
  CreateMessageRequest | ElicitRequest | ListRootsRequest;

export interface InputRequests {
  [key: string]: InputRequest;
}

export type InputResponse =
  CreateMessageResult | ElicitResult | ListRootsResult;

export interface InputResponses {
  [key: string]: InputResponse;
}
```

The keys are assigned by the server when issuing the requests. The client
will send the response for each request using the corresponding key.
For example, a server might send the following input requests:

```json5 theme={null}
"inputRequests": {
  // Elicitation request.
  "github_login": {
    "method": "elicitation/create",
    "params": {
      "mode": "form",
      "message": "Please provide your GitHub username",
      "requestedSchema": {
        "type": "object",
        "properties": {
          "name": {
            "type": "string"
          }
        },
        "required": ["name"]
      }
    }
  },
  // Sampling request.
  "capital_of_france" : {
    "method": "sampling/createMessage",
    "params": {
      "messages": [
        {
          "role": "user",
          "content": {
            "type": "text",
            "text": "What is the capital of France?"
          }
        }
      ],
      "modelPreferences": {
        "hints": [
          {
            "name": "claude-3-sonnet"
          }
        ],
        "intelligencePriority": 0.8,
        "speedPriority": 0.5
      },
      "systemPrompt": "You are a helpful assistant.",
      "maxTokens": 100
    }
  }
}
```

The client would then send the responses in the following form:

```json5 theme={null}
"inputResponses": {
  // Elicitation response (ElicitResult).
  "github_login": {
    "action": "accept",
    "content": {
      "name": "octocat"
    }
  },
  // Sampling response (CreateMessageResult).
  "capital_of_france": {
    "role": "assistant",
    "content": {
      "type": "text",
      "text": "The capital of France is Paris."
    },
    "model": "claude-3-sonnet-20240307",
    "stopReason": "endTurn"
  }
}
```

The schema looks like this:

```typescript theme={null}
export interface InputRequiredResult extends Result {
  // Requests issued by the server that must be complete before the
  // client can retry the original request.
  inputRequests?: InputRequests;
  // Request state to be passed back to the server when the client
  // retries the original request.
  // Note: The client must treat this as an opaque blob; it must not
  // interpret it in any way.
  requestState?: string;
}

// RequestParams type that includes input responses and request state.
// These parameters may be included in any client-initiated request.
export interface InputResponseRequestParams extends RequestParams {
  // New field to carry the responses for the server's requests from the
  // InputRequiredResult message. For each key in the response's inputRequests
  // field, the same key must appear here with the associated response.
  inputResponses?: InputResponses;
  // Request state passed back to the server from the client.
  requestState?: string;
}
```

Since this change creates a polymorphic response for method calls like `tools/call`, we are introducing a new field to `Result` which indicate the `ResultType`. The client should parse this field to determine the type of the `Result` contained in the message. If this field is not provided, the Client should assume a `ResultType` of `"complete"` for backwards compatibility.

Extensions **MAY** add additional `ResultType` values. The set of supported `ResultType` values **MUST** be created from the set defined in the core protocol and include any additional values of supported extensions that are advertised via capabilities.

The Client **SHOULD** treat unrecognized values as invalid protocol responses.

The schema change will look like this:

```typescript theme={null}
/**
 * Common result fields.
 *
 * @category Common Types
 */
export interface Result {
  _meta?: MetaObject;
  // New field to indicate the type of the result, which allows the client to determine how to parse the result object. If no resultType is specified "complete" should be assumed.
  resultType: ResultType;
  [key: string]: unknown;
}

export type ResultType =
  | "complete" // the request completed successfully and the result contains the final content.
  | "input_required" // the request is incomplete and the result contains an {@link InputRequiredResult} object
  | string; // open to extensions
```

We anticipate this field will be useful for future extensibility, as it allows us to introduce new types of results and can also apply to `tasks` as well.

These types will be used in two different workflows, one for ephemeral
tools and another for persistent tools.

### Server-Initiated Request Support for Client Requests

Many `ClientRequest` don't have clear use cases where a Server would need to
request more information from the Client. This SEP builds upon [SEP-2260](https://modelcontextprotocol.io/seps/2260-Require-Server-requests-to-be-associated-with-Client-requests) and further restricts when a Server can send a Server-Initiated Request to the Client.

Servers MAY send `InputRequiredResult` responses on the following Client Requests:

| ClientRequest | ServerResult | InputRequiredResult Supported |
| - | - | - |
| `GetPromptRequest` | `GetPromptResult` | Yes |
| `ReadResourceRequest` | `ReadResourceResult` | Yes |
| `CallToolRequest` | `CallToolResult` | Yes |
| `GetTaskPayloadRequest` | `GetTaskPayloadResult` | Yes |

Servers MUST NOT send `InputRequiredResult` responses on any other Client Requests. The below table represents what `ClientRequest`s this excludes at the writing of this SEP.

| ClientRequest | InputRequiredResult Supported |
| - | - |
| `PingRequest` | No |
| `InitializeRequest` | No |
| `CompleteRequest` | No |
| `SetLevelRequest` | No |
| `ListPromptsRequest` | No |
| `ListResourcesRequest` | No |
| `ListResourceTemplatesRequest` | No |
| `SubscribeRequest` | No |
| `UnsubscribeRequest` | No |
| `ListToolsRequest` | No |
| `GetTaskRequest` | No |
| `ListTasksRequest` | No |
| `CancelTaskRequest` | No |
| `TaskInputResponseRequest` | No |

### Ephemeral Tool Workflow

For the ephemeral use case, in addition to input requests, we introduce
the concept of request state. In cases where the server needs more
information, the request state is sent to the client which echoes back
the state to the server, allowing the server to remain stateless.

We will adopt the following workflow for ephemeral tools:

1. Client sends tool call request.
2. Server sends back a single response indicating that the request is
   incomplete. The response may include input requests that the client
   must complete. It may also include some request state that the client
   must return back to the server. This response terminates the original
   request. It will normally be sent as a single response, not on an
   SSE stream, although for now (this may change in a future SEP) it is
   also legal to send this response on an SSE stream following (e.g.)
   progress notifications. If this incomplete response is sent on an
   SSE stream, it must be the last message on the SSE stream, just as if
   it were a normal response.
3. Client sends a new tool call request, completely independent of the
   original one. This new tool call includes responses to the input
   requests from step 2. It also includes the request state specified by
   the server in step 2.
4. Server sends back a CallToolResponse.

```mermaid theme={null}
sequenceDiagram
    participant U as User
    participant C as Client
    participant S as Server (Stateless)
    C->>S: tools/call (id: 1)
    note right of S: Server needs more info<br/>Generates requestState
    S-->>C: InputRequiredResult (id: 1, inputRequests, requestState)
    note over C,S: Initial Request Terminated

    C->>U: Prompts user for input
    U-->>C: Provides responses

    C->>S: tools/call (id: 2, inputResponses, requestState)
    note right of S: Server reconstitutes state<br/>Completes execution
    S-->>C: Result (id: 2, final content)
```

Note that the requests in steps 1 and 3 are completely independent: the
server that processes the request in step 3 does not need any
information that is not directly present in the request. To support this decoupling the JsonRPC Id MUST be different between the requests sent in step 1 and step 3.

Note that both the "inputRequests" and "requestState" fields affect
only the client's next retry of the original request. They will not
be used for any other request that the client may be sending in parallel
(e.g., a tool list or even another tool call).

<details>
  <summary>Click to expand Example Flow for Ephemeral Tools</summary>
  **Example Flow for Ephemeral Tools**

  Note: This is a contrived example, just to illustrate the flow.

  1. The client sends the initial call tool request:

  ```json theme={null}
  {
    "jsonrpc": "2.0",
    "id": 2,
    "method": "tools/call",
    "params": {
      "name": "get_weather",
      "arguments": {
        "location": "New York"
      }
    }
  }
  ```

  2. The server responds with an incomplete response, indicating that the
     client needs to respond to an elicitation request in order for the tool
     call to complete, and including request state to be passed back:

  ```json theme={null}
  {
    "jsonrpc": "2.0",
    "id": 2,
    "result": {
      "resultType": "input_required",
      "inputRequests": {
        "github_login": {
          "method": "elicitation/create",
          "params": {
            "mode": "form",
            "message": "Please provide your GitHub username",
            "requestedSchema": {
              "type": "object",
              "properties": {
                "name": {
                  "type": "string"
                }
              },
              "required": ["name"]
            }
          }
        }
      },
      "requestState": "foo"
    }
  }
  ```

  3. The client then retries the original tool call, this time including the
     responses to the input server request and the request state:

  ```json theme={null}
  {
    "jsonrpc": "2.0",
    "id": 3,
    "method": "tools/call",
    "params": {
      "name": "get_weather",
      "arguments": {
        "location": "New York"
      },
      "inputResponses": {
        "github_login": {
          "action": "accept",
          "content": {
            "name": "octocat"
          }
        }
      },
      "requestState": "foo"
    }
  }
  ```

  4. Finally, the server completes the tool call:

  ```json theme={null}
  {
    "jsonrpc": "2.0",
    "id": 3,
    "result": {
      "resultType": "complete",
      "content": [
        {
          "type": "text",
          "text": "Current weather in New York:\nTemperature: 72°F\nConditions: Partly cloudy"
        }
      ],
      "isError": false
    }
  }
  ```
</details>

#### Real-World Example for Ephemeral Workflow

This example demonstrates how `requestState` enables a multi-round-trip
elicitation flow driven by [Azure DevOps custom
rules](https://learn.microsoft.com/en-us/azure/devops/organizations/settings/work/custom-rules?view=azure-devops).
The scenario involves an `update_work_item` tool that transitions a Bug
work item to "Resolved." ADO custom rules require specific fields when
certain state transitions occur, and the server uses iterative
elicitation to gather them — accumulating context in `requestState`
across rounds so that the final update can be executed without any
server-side storage.

<details>
  <summary>Click to expand ADO Custom Rules Example</summary>

  **Background — ADO Custom Rules in effect:**

  * *Rule 1:* When State changes to "Resolved" → require the "Resolution"
    field (e.g., Fixed, Won't Fix, Duplicate, By Design).
  * *Rule 2:* When Resolution is "Duplicate" → require the "Duplicate Of"
    field (a link to the original work item).

  ##### Round 1 — Tool call triggers state change, server elicits Resolution

  1. The client invokes the `update_work_item` tool to resolve Bug #4522:

  ```json theme={null}
  {
    "jsonrpc": "2.0",
    "id": 1,
    "method": "tools/call",
    "params": {
      "name": "update_work_item",
      "arguments": {
        "workItemId": 4522,
        "fields": { "System.State": "Resolved" }
      }
    }
  }
  ```

  2. The server recognizes that setting State to "Resolved" triggers
     Rule 1, which requires a Resolution value. Rather than failing the
     call, the server returns an incomplete response with an elicitation
     request. No `requestState` is needed yet, since the original tool
     call arguments will be re-sent on retry:

  ```json theme={null}
  {
    "jsonrpc": "2.0",
    "id": 1,
    "result": {
      "resultType": "input_required",
      "inputRequests": {
        "resolution": {
          "method": "elicitation/create",
          "params": {
            "message": "Resolving Bug #4522 requires a resolution. How was this bug resolved?",
            "requestedSchema": {
              "type": "object",
              "properties": {
                "resolution": {
                  "type": "string",
                  "enum": ["Fixed", "Won't Fix", "Duplicate", "By Design"],
                  "description": "Resolution type for this bug"
                }
              },
              "required": ["resolution"]
            }
          }
        }
      }
    }
  }
  ```

  3. The user selects "Duplicate". The client retries the original tool
     call with the elicitation response:

  ```json theme={null}
  {
    "jsonrpc": "2.0",
    "id": 2,
    "method": "tools/call",
    "params": {
      "name": "update_work_item",
      "arguments": {
        "workItemId": 4522,
        "fields": { "System.State": "Resolved" }
      },
      "inputResponses": {
        "resolution": {
          "action": "accept",
          "content": { "resolution": "Duplicate" }
        }
      }
    }
  }
  ```

  ##### Round 2 — Resolution triggers another rule, server elicits Duplicate Of

  4. The server merges the user's response and sees that Resolution =
     "Duplicate" triggers Rule 2, requiring a "Duplicate Of" link. It
     returns another incomplete response, this time encoding the
     already-gathered resolution in `requestState` so it is available
     regardless of which server instance handles the next retry:

  ```json theme={null}
  {
    "jsonrpc": "2.0",
    "id": 2,
    "result": {
      "resultType": "input_required",
      "inputRequests": {
        "duplicate_of": {
          "method": "elicitation/create",
          "params": {
            "message": "Since this is a duplicate, which work item is the original?",
            "requestedSchema": {
              "type": "object",
              "properties": {
                "duplicateOfId": {
                  "type": "number",
                  "description": "Work item ID of the original bug"
                }
              },
              "required": ["duplicateOfId"]
            }
          }
        }
      },
      "requestState": "eyJyZXNvbHV0aW9uIjoiRHVwbGljYXRlIn0..."
    }
  }
  ```

  5. The user provides the original work item ID. The client retries the
     tool call, echoing back the `requestState` and including the new
     elicitation response:

  ```json theme={null}
  {
    "jsonrpc": "2.0",
    "id": 3,
    "method": "tools/call",
    "params": {
      "name": "update_work_item",
      "arguments": {
        "workItemId": 4522,
        "fields": { "System.State": "Resolved" }
      },
      "inputResponses": {
        "duplicate_of": {
          "action": "accept",
          "content": { "duplicateOfId": 4301 }
        }
      },
      "requestState": "eyJyZXNvbHV0aW9uIjoiRHVwbGljYXRlIn0..."
    }
  }
  ```

  ##### Final — Server completes the update

  6. The server decodes the `requestState` (which contains the
     resolution), reads the `inputResponses` (which contains the
     duplicate ID), and now has all required fields. It completes the
     tool call:

  ```json theme={null}
  {
    "jsonrpc": "2.0",
    "id": 3,
    "result": {
      "resultType": "complete",
      "content": [
        {
          "type": "text",
          "text": "Bug #4522 resolved as Duplicate of Bug #4301. State set to Resolved and duplicate link created."
        }
      ],
      "isError": false
    }
  }
  ```

  **Key takeaway:** Across both elicitation rounds, the server held no
  in-memory or persisted state. The `requestState` field carried the
  accumulated context through the client, and any server instance could
  have handled any individual round.
</details>

#### Use Cases for Request State

The "requestState" mechanism provides a mechanism for doing multiple
round trips on the same logical request. There are two main use-cases
for this.

##### Use Case 1: Rolling Upgrades

Let's say that you are doing a rolling upgrade of your horizontally
scaled server instances to deploy a new version of a tool implementation.
The old version had two input requests with keys "github_login" and
"google_login". However, in the new version of the tool implementation,
it still uses the "github_login" input request, but it replaces the
"google_login" input request with a new "microsoft_login" input request.

If the first request goes to an old version of the server but the second
attempt (that includes the input responses) goes to a new version
of the server, then the server will see the result for "github_login",
which it needs, but it won't see the result for "microsoft_login".
(It will also see the result for "google_login", but it no longer needs
that, so it doesn't matter.) At this point, the server needs to send a
new input request for "microsoft_login", but it also doesn't want
to lose the answer that it's already gotten for "github_login", so it
would use the kind of state proposed in 1685 to retain that information
without having to store the state on the server side.

The workflow here would look like this:

1. Client sends tool call request that hits a server instance running
   the old version.
2. Server sends back an incomplete response indicating the input
   requests for "github_login" and "google_login".
3. Client sends a new tool call request that includes the responses to
   the input requests for "github_login" and "google_login". This
   time it hits a server instance running the new version.
4. Server sends back another incomplete response indicating the
   input request for "microsoft_login", which the client has not
   already provided. However, the response also includes request state
   containing the already-provided "github_login" response, so that the
   client does not need to prompt the user for the same information a
   second time.
5. Client sends a third tool call request that includes the response to
   the "microsoft_login" input request as well as echoing back the
   request state provided by the server in step 4.
6. Server now sees the "github_login" info in the request state and the
   "microsoft_login" state in the input responses, so the request
   now contains everything the server needs to perform the tool call and
   send back a complete response.

##### Use Case 2: Load Shedding

Let's say that you have an MCP server instance that is processing a bunch
of tool calls and notices that it's too heavily loaded, so it wants to
move one of the ongoing tool calls to a different server instance.
However, it has already done a significant amount of processing on that
tool call, so it does not want to simply fail the call and have the
client start over from scratch on another server instance; instead, it
wants to preserve the state it has already accumulated, so that
whichever server instance resumes processing can pick up from where the
original server instance left off. This can be accomplished by sending
an incomplete request that contains request state but does not contain
any input requests.

The workflow here would look like this:

1. Client sends the original request, which the load balancers route
   to server instance A.
2. Server instance A does a bunch of computation before deciding that it
   needs to shed load. It sends an incomplete response with its
   accumulated state in the `requestState` field but without the
   `inputRequests` field.
3. Client retries the request with the `requestState` field attached.
   The load balancers route this request to server instance B.
4. Server instance B starts from the state it sees in the `requestState`
   field, thus picking up the computation from where server instance A
   left off, and eventually returning a complete response.

#### Protocol Requirements for Ephemeral Workflow

1. **Server Behavior:**
   * Servers MAY respond to any client-initiated request with a
     `InputRequiredResult`. This message MAY be sent either
     as a standalone response or as the final message on an SSE stream,
     although implementations are encouraged to prefer the former.
     If using an SSE stream, servers MUST NOT send any message on the
     stream after the incomplete response message.
   * The `InputRequiredResult` MAY include an
     `inputRequests` field.
   * The `InputRequiredResult` MAY include a
     `requestState` field. If specified, this field is an opaque
     string that is meaningful only to the server. Servers are free to
     encode the state in any format (e.g., plain JSON, base64-encoded
     JSON, encrypted JWT, serialized binary, etc.).
   * If a request contains a `requestState` field, servers MUST always
     validate that state, as the client is an untrusted intermediary.
     If tampering is a concern, servers SHOULD encrypt the `requestState`
     field using an encryption algorithm of their choice (e.g., they can
     use AES-GCM or a signed JWT) to ensure both confidentiality and
     integrity. Note that there is also a risk of replaying/hijacking
     attacks, where an authenticated attacker resends state that was
     originally sent to a different user. Therefore, if the request
     state contains any data that is specific to the original user, the
     server MUST use some mechanism to cryptographically bind the data
     to the original user and MUST verify that the `requestState` data
     sent by the client is associated with the currently authenticated
     user. Servers using plaintext state MUST treat the decoded
     values as untrusted input and validate them the same way they would
     validate any client-supplied data.

2. **Client Behavior:**
   * If a client receives an `InputRequiredResult` message,
     if the message contains the `inputRequests` field, then the client
     MUST construct the requested input before retrying the original
     request. In contrast, if the message does *not* contain the
     `inputRequests` field, then the client MAY retry the original
     request immediately.
   * If a client receives a `InputRequiredResult` message
     that contains the `requestState` field, it MUST echo back the
     exact value of that field when retrying the original request.
     Clients MUST NOT inspect, parse, modify, or make any assumptions
     about the `requestState` contents. If the `InputRequiredResult` does
     not contain a `requestState` field, the client MUST NOT include one
     in the retry.

### Persistent Tool Workflow

The persistent tool workflow will leverage Tasks. [`Tasks`](https://modelcontextprotocol.io/specification/draft/basic/utilities/tasks) already provide a mechanism to indicate that more information is needed to complete the request. The `input_required` Task Status allows the server to indicate that additional information is needed to complete processing the task.

The workflow for `Tasks` is as follows:

1. Server sets Task Status to `input_required`. The server can pause
   processing the request at this point.
2. Client retrieves the Task Status by calling `tasks/get` and sees that more information is needed.
3. Client calls `tasks/result`
4. Server returns the `InputRequests` object.
5. Client calls `tasks/input_response` request that includes an `InputResponses` object along with `Task` metadata field.
6. Server resumes processing sets TaskStatus back to `working`.

```mermaid theme={null}
sequenceDiagram
    participant U as User
    participant C as Client
    participant S as Server (Stateful)
    C->>S: tools/call (id: 1, task config)
    S-->>C: Result (id: 1, taskId, status: working)

    note over C,S: Client polls for status
    C->>S: tasks/get (id: 2, taskId)
    S-->>C: Result (id: 2, status: input_required)

    C->>S: tasks/result (id: 3, taskId)
    S-->>C: Result (id: 3, inputRequests)

    C->>U: Prompts user for input
    U-->>C: Provides responses

    C->>S: tasks/input_response (id: 4, taskId, inputResponses)
    S-->>C: Result (id: 4, acknowledged)

    note over C,S: Processing resumes, Client polls
    C->>S: tasks/get (id: 5, taskId)
    S-->>C: Result (id: 5, status: completed)

    C->>S: tasks/result (id: 6, taskId)
    S-->>C: Result (id: 6, final content)
```

Since `Tasks` are likely longer running, have state associated with them, and are likely more costly to compute, the request for more information does not end the originally requested operation (e.g., the tool call). Instead, the server can resume processing once the necessary information is provided.

To align with MRTR semantics, the server will respond to the `tasks/result` request with a `InputRequests` object. Both of these will have the same JsonRPC `id`. When the client responds with a `InputResponses` object this is a new client request with a new JSONRPC `id` and therefore needs a new method name. We propose `tasks/input_response`.

The above workflow and below example do not leverage any of the optional Task Status Notifications although this SEP does not preclude their use.

<details>
  <summary>Click to expand Example Flow for Persistent Tools</summary>

  The below example walks through the entire Task Message flow for a Echo Tool which can request additional information from the client via Elicitation.

  1. **Client Request** to invoke EchoTool.

  ```json theme={null}
  {
    "jsonrpc": "2.0",
    "id": 1,
    "method": "tools/call",
    "params": {
      "name": "echo",
      "task": {
        "ttl": 60000
      }
    }
  }
  ```

  2. **Server Response** with a `Task`

  ```json theme={null}
  {
    "id": 1,
    "jsonrpc": "2.0",
    "result": {
      "task": {
        "taskId": "echo_dc792e24-01b5-4c0a-abcb-0559848ca3c5",
        "status": "working",
        "statusMessage": "Task has been created for echo tool invocation.",
        "createdAt": "2026-01-27T03:32:48.3148180Z",
        "lastUpdatedAt": "2026-01-27T03:32:48.3148180Z",
        "ttl": 60000,
        "pollInterval": 100
      }
    }
  }
  ```

  3. **Client Request** periodically checks the status of the `Task` using
     `tasks/get`.

  ```json theme={null}
  {
    "jsonrpc": "2.0",
    "id": 2,
    "method": "tasks/get",
    "params": {
      "taskId": "echo_dc792e24-01b5-4c0a-abcb-0559848ca3c5"
    }
  }
  ```

  4. **Server Response** with Task status `input_required`

  ```json theme={null}
  {
    "id": 2,
    "jsonrpc": "2.0",
    "result": {
      "taskId": "echo_dc792e24-01b5-4c0a-abcb-0559848ca3c5",
      "status": "input_required",
      "statusMessage": "Input Required to Proceed call tasks/result",
      "createdAt": "2026-01-27T03:38:07.7534643Z",
      "lastUpdatedAt": "2026-01-27T03:38:07.7534643Z",
      "ttl": 60000,
      "pollInterval": 100
    }
  }
  ```

  5. **Client Request** sends message `tasks/result` to discover what input is
     required to proceed.

  ```json theme={null}
  {
    "jsonrpc": "2.0",
    "id": 3,
    "method": "tasks/result",
    "params": {
      "taskId": "echo_dc792e24-01b5-4c0a-abcb-0559848ca3c5"
    }
  }
  ```

  6. **Server Response** returns `inputRequests` to request additional input

  ```json theme={null}
  {
    "id": 3,
    "jsonrpc": "2.0",
    "result": {
      "resultType": "input_required",
      "inputRequests": {
        "echo_input": {
          "method": "elicitation/create",
          "params": {
            "mode": "form",
            "message": "Please provide the input string to echo back",
            "requestedSchema": {
              "type": "object",
              "properties": {
                "input": { "type": "string" }
              },
              "required": ["input"]
            }
          }
        }
      }
    },
    "_meta": {
      "io.modelcontextprotocol/related-task": {
        "taskId": "echo_dc792e24-01b5-4c0a-abcb-0559848ca3c5"
      }
    }
  }
  ```

  7. **Client Request** presents the Elicitation to the user and collects the
     input, then sends message to the server.

  ```json theme={null}
  {
    "jsonrpc": "2.0",
    "id": 4,
    "method": "tasks/input_response",
    "params": {
      "inputResponses": {
        "echo_input": {
          "action": "accept",
          "content": {
            "input": "Hello World!"
          }
        }
      },
      "_meta": {
        "io.modelcontextprotocol/related-task": {
          "taskId": "echo_dc792e24-01b5-4c0a-abcb-0559848ca3c5"
        }
      }
    }
  }
  ```

  8. **Server Response** Server should acknowledge the receipt of the
     'tasks/input_response' message by sending a 'JSONRPCResponse'. If the message
     was successfully received a `JSONRPCResultResponse` is sent including the
     `taskId`. If an error occurs, a `JSONRPCErrorResponse` is sent. The server
     can now proceed to complete the `Task` using the provided input, and the
     `Task` status changes to `Working`.

  ```json theme={null}
  {
    "id": 4,
    "jsonrpc": "2.0",
    "result": {
      "_meta": {
        "io.modelcontextprotocol/related-task": {
          "taskId": "echo_dc792e24-01b5-4c0a-abcb-0559848ca3c5"
        }
      }
    }
  }
  ```

  9. **Client Request** continues to poll the input status using `tasks/get`
     until server responds with Task Status of `Completed`

  ```json theme={null}
  {
    "jsonrpc": "2.0",
    "id": 5,
    "method": "tasks/get",
    "params": {
      "taskId": "echo_dc792e24-01b5-4c0a-abcb-0559848ca3c5"
    }
  }
  ```

  10. **Server Response** with Task status `completed`

  ```json theme={null}
  {
    "id": 5,
    "jsonrpc": "2.0",
    "result": {
      "taskId": "echo_dc792e24-01b5-4c0a-abcb-0559848ca3c5",
      "status": "completed",
      "statusMessage": "Task has been completed successfully, call tasks/result",
      "createdAt": "2026-01-27T03:38:07.7534643Z",
      "lastUpdatedAt": "2026-01-27T03:38:08.1234567Z",
      "ttl": 60000,
      "pollInterval": 100
    }
  }
  ```

  11. **Client Request** calls `tasks/result` to get the final result of the
      `Task` from the server.

  ```json theme={null}
  {
    "id": 6,
    "jsonrpc": "2.0",
    "method": "tasks/result",
    "params": {
      "taskId": "echo_dc792e24-01b5-4c0a-abcb-0559848ca3c5"
    }
  }
  ```

  12. **Server Response** with the final result of the `Task`

  ```json theme={null}
  {
    "id": 6,
    "jsonrpc": "2.0",
    "result": {
      "resultType": "complete",
      "isError": false,
      "content": [
        {
          "type": "text",
          "text": "Echo: Hello World!"
        }
      ],
      "_meta": {
        "io.modelcontextprotocol/related-task": {
          "taskId": "echo_dc792e24-01b5-4c0a-abcb-0559848ca3c5"
        }
      }
    }
  }
  ```
</details>

#### Protocol Requirements for Persistent Workflow

1. **Server Behavior:**
   * Servers MAY respond to `tasks/get` by indicating that the task
     is in state `input_required`.
   * Servers MUST include an `inputRequests` field in the
     `tasks/result` response when the task is in state `input_required`.

2. **Client Behavior:**
   * When `tasks/get` shows state `input_required`, clients MUST call
     `tasks/result` to get the input requests. Clients SHOULD construct the results of those requests, and then call `tasks/input_response` with the input responses to provide the required input for the task.
   * Clients MAY choose not to fulfill the input requests, in which case they can cancel the task.

### Interactions Between Ephemeral and Persistent Workflows

If a tool implementation needs the client to respond to a set of
input requests before it can even start processing but then later
needs to do persistent processing, it can start using the ephemeral
workflow and then switch to the persistent workflow by creating a task
at that point. This avoids the need for the server to store state until
it actually has the information needed to start processing the request.
This workflow would look like this:

1. Client sends tool call request with task metadata.
2. Server sends back `inputRequests` response indicating that more information is needed to process the request. This terminates the original request.
3. Client sends a new tool call request, completely independent of the
   original one, which includes the `inputResponses` object along with the task metadata.
4. Server sends back a task ID, indicating that it will be processing the
   request in the background. All subsequent interaction will be done
   via the Tasks API.

Note that the opposite is not true: Once a tool implementation returns a
task, it has committed to storing state on the server side for the
duration of the task, and there is no way to transition back to the
ephemeral model. All subsequent interactions must be performed via the
Tasks API.

### Guidance for Error Handling

This section provides implementation guidance for error handling in scenarios where the client provides unexpected or malformed data in the `inputResponses` object.

As with any received request, the server SHOULD validate the data provided by the client is a valid `inputResponses` object and that the information inside can be correctly parsed. Protocol errors, like malformed JSON, invalid schema, or internal server errors which prevent the processing of the request should return a `JSONRPCErrorResponse` with an appropriate error code and message.

If additional parameters are provided in the `inputResponses` object The server SHOULD treat these as optional parameters. Therefore it SHOULD ignore any unexpected information in the `inputResponses` object that it does not recognize or need.

The client may also fail to send all the information requested in previous `inputRequests`. If the missing information requested is necessary for the server to process the request, then it SHOULD respond with a new `InputRequiredResult`.

We discussed having a specific application level error code returned, however the client may not have enough information to recover in all scenarios. Therefore, we decided to rely on the existing mechanics of requesting more input via `InputRequiredResult` to ensure a client can always recover by having the server request the necessary information again.

Malicious clients could intentionally send incorrect information in the `inputResponses` object, and generate load on the server by causing it to repeatedly request the same information. However, this is not a new concern introduced by this workflow, since malicious clients could already generate load by sending malformed requests. Server implementors can use standard techniques like rate limiting and throttling to protect themselves from such attacks.

In the ephemeral workflow, this would look like the following:

1. The client retries the original tool call, this time including the `inputResponses` object, but the response is missing required information that the server needs to process the request.

```json theme={null}
{
  "jsonrpc": "2.0",
  "id": 3,
  "method": "tools/call",
  "params": {
    "name": "get_weather",
    "arguments": {
      "location": "New York"
    },
    "inputResponses": {
      "not_requested_info": {
        "action": "accept",
        "content": {
          "not_requested_param_name": "Information the server did not request"
        }
      }
    }
  }
}
```

2. The server responds with an incomplete response, indicating that the client needs to respond to an elicitation request in order for the tool call to complete, and including request state to be passed back:

```json theme={null}
{
  "jsonrpc": "2.0",
  "id": 2,
  "result": {
    "resultType": "input_required",
    "inputRequests": {
      "github_login": {
        "method": "elicitation/create",
        "params": {
          "mode": "form",
          "message": "Please provide your GitHub username",
          "requestedSchema": {
            "type": "object",
            "properties": {
              "name": {
                "type": "string"
              }
            },
            "required": ["name"]
          }
        }
      }
    }
  }
}
```

2. The Server responds with an incomplete response, indicating that the client needs to provide missing information for the request to succeed.

In the persistent workflow, this would look like the following:
Step 7 from above: **Client Request** The client mistakenly or maliciously sends unexpected, but well-formed data to the server in response to the input request.

```json theme={null}
{
  "jsonrpc": "2.0",
  "id": 4,
  "method": "tasks/input_response",
  "params": {
    "inputResponses": {
      "echo_input": {
        "action": "accept",
        "content": {
          "not_requested_parameter": "Information the server did not request."
        }
      }
    },
    "_meta": {
      "io.modelcontextprotocol/related-task": {
        "taskId": "echo_dc792e24-01b5-4c0a-abcb-0559848ca3c5"
      }
    }
  }
}
```

Step 8 from above. **Server Response** Server acknowledges the receipt of the response by sending a `JSONRPCResultResponse`. However, since the response is missing required information, the server does not proceed with processing the task and leaves the Task status as `input_required`. The next time the client calls `tasks/result`, the server responds with a new `inputRequest` requesting the necessary information again.

```json theme={null}
{
  "id": 4,
  "jsonrpc": "2.0",
  "result": {
    "_meta": {
      "io.modelcontextprotocol/related-task": {
        "taskId": "echo_dc792e24-01b5-4c0a-abcb-0559848ca3c5"
      }
    }
  }
}
```

## Rationale

We considered a bidirectional stream approach to replace SSE streams.
However, that approach would have made the wire protocol more
complicated (e.g., it would have required HTTP/2 or HTTP/3). Also, it
would not have eliminated problems for environments that cannot support
long-lived connections, nor would it have addressed fault tolerance
issues.

There was discussion about whether the input requests should be a
map or just a single object, possibly leveraging some field inside of
the requests (e.g., the elicitation ID) to differentiate between them.
We decided that the map makes sense, since it structurally guarantees
the uniqueness of keys, which will avoid the need for explicit checks in
SDKs and applications to avoid conflicts.

In the persistent workflow, we considered including the input requests
directly in the `tasks/get` response, rather than requiring the client
to see the `input_required` status and then call `tasks/result` to get
the input requests. We decided to keep those two things separate in
deference to implementations that use separate infrastructure for task
state and for the actual tool implementation; the idea is that the
`tasks/get` call should have a consistent latency profile, regardless of
what the task state actually is. We recognize that this requires an
extra round-trip to the server, but we can optimize this in the future
if becomes a problem.

## Backward Compatibility

Today many sdks support elicitation via an in-line but async fashion which waits for
the elicitation response before sending the tool call response on the original SSE stream, this works for MCP Servers that are a single-process or can ensure sticky routing of requests.

```python theme={null}
def my_tool():
  do_work()
  await elicit_more_info()
  do_more_work()
  return tool_result
```

SDKs MAY continue to support this style of elicitation for existing tools and for backwards compatibility, however, they SHOULD mark this pattern as legacy/deprecated.

Moving forward examples and SDKs need to support the new style of elicitation where the code can not assume the same process is handling both tool calls. This programming model is less appealing, however it ensures that MCP Servers can go from a single process Stdio MCP server to a multi-process remote MCP Server without major rewrites, and ensures we have a single recommended way to do elicitation moving forward.

```python theme={null}
def my_tool(request):
  if(request.requestState):
      state = decode(request.requestState)
  if(request.inputResponses):
      additionalInfo = decode(request.inputResponses)

  do_work(state, additionalInfo)
  if(more_info_needed):
    return IncompleteResponse();
  else
    do_more_work()
    return tool_result
```

Other options considered here were to have two separate programming models that developers could choose between based on their MCP Server deployment single-process or multi-process to continue to support the await semantics, however this would have added complexity to the developer experience, and would have made it more difficult for developers to switch between single-process and multi-process deployments.

## Security Implications

Because `requestState` passes through the client, malicious or
compromised clients could attempt to modify it to alter server behavior,
bypass authorization checks, or corrupt server logic. To mitigate this,
we require servers to validate this state as described in the protocol
requirements above.

## Reference Implementation

TBD

### Acknowledgments

Thanks to Luca Chang (@LucaButBoring) for his valuable input on how to
integrate input requests into Tasks.