# SEP-2468: Recommend Issuer (iss) Parameter in MCP Auth Responses
Source: https://modelcontextprotocol.io/seps/2468-recommend-issuer-claim-for-auth

Recommend Issuer (iss) Parameter in MCP Auth Responses

Final

Standards Track

> [!NOTE]
>
> This SEP has reached Final status and is preserved as a historical record of
> the design as accepted. Changes made to the protocol after finalization are
> not reflected here. Refer to the [current
> specification](/specification/latest) and its changelog for authoritative
> requirements.

| Field | Value |
| - | - |
| **SEP** | 2468 |
| **Title** | Recommend Issuer (iss) Parameter in MCP Auth Responses |
| **Status** | Final |
| **Type** | Standards Track |
| **Created** | 2026-03-25 |
| **Author(s)** | Emily Lauber ([@EmLauber](https://github.com/EmLauber)) |
| **Sponsor** | [@pcarleton](https://github.com/pcarleton) |
| **PR** | [#2468](https://github.com/modelcontextprotocol/modelcontextprotocol/pull/2468) |

***

## Abstract

This SEP proposes recommending the inclusion and requiring the validation of an explicit issuer (iss) parameter in Model Context Protocol (MCP) authorization responses to mitigate authorization mix‑up attacks. By binding authorization responses to a specific authorization server identity, MCP clients can reliably detect and reject responses originating from an unexpected issuer, improving protocol robustness in multi‑identity provider (IdP) environments. This SEP follows the specifications defined in [RFC9207](https://datatracker.ietf.org/doc/rfc9207/).

## Motivation

The Model Context Protocol increasingly operates in environments where multiple authorization servers, identity providers, and intermediaries coexist. In such environments, OAuth mix‑up attacks become a realistic threat. Mix-up attacks are when an attacker causes a client to associate an authorization response with the wrong authorization server, potentially leading to token leakage or privilege escalation.

OAuth specifications describe two mitigations for mix‑up attacks: requiring issuer (*iss*) parameter or using a unique redirect_uri for each issuer a client interacts with. A unique redirect_uri per issuer is not possible with Client ID Metadata Documents (the recommended registration approach) and is operationally expensive with Dynamic Client Registration. As such, the recommendation is for MCP environments to leverage the issuer mitigation.

Requiring an explicit iss parameter in MCP authorization responses provides a simple, interoperable, and well‑understood mechanism to bind responses to the correct authorization server and prevent mix‑up attacks by construction. Since not every authorization server sends the issuer parameter though, this SEP proposes a MUST for clients to validate issuer if provided and a SHOULD for authorization servers supporting MCP scenarios. Future SEPs and releases may change the SHOULD to a MUST.

## Specification

### Issuer Parameter Requirement

MCP authorization servers SHOULD include an issuer (*iss*) parameter in authorization responses, including error responses, as defined in [RFC9207](https://datatracker.ietf.org/doc/html/rfc9207#section-2). Authorization servers that do so MUST advertise it by setting `authorization_response_iss_parameter_supported: true` in their authorization server metadata.

The `iss` parameter MUST:

* Exactly match the issuer identifier advertised via metadata discovery
* Be a URL that uses the `https` scheme without query or fragment components ([RFC 8414 Section 2](https://datatracker.ietf.org/doc/html/rfc8414#section-2))

### Client Validation Requirements

MCP clients MUST validate the *iss* parameter in authorization responses by:

* Determining the expected issuer for the authorization request
* Comparing the received *iss* value against the expected issuer
* Rejecting the authorization response if the values do not match exactly

If issuer validation fails, the client **MUST** treat the response as invalid and abort the authorization flow.

## Rationale

The iss value is already used in OpenID Connect and JWT‑based token validation. Extending its use to MCP authorization responses:

* Leverages existing ecosystem knowledge and tooling
* Avoids introducing MCP‑specific security mechanisms
* Provides a clear and auditable security for deployments

### Alternatives considered

Introducing MCP‑specific issuer binding fields

* Rejected in favor of reusing established OAuth/OIDC mechanisms.

Requiring unique redirect_uri per issuer

* CIMD metadata documents are static and cannot enumerate every issuer; with DCR it is technically possible but DCR has operational drawbacks in MCP deployments that make it undesirable to depend on for a security property. RFC 9207 works uniformly across registration approaches.

Discarding `iss` when the server does not advertise support (strict RFC 9207 §2.4 SHOULD)

* RFC 9207 §2.4 recommends that clients SHOULD discard responses carrying `iss` from servers that do not set `authorization_response_iss_parameter_supported`, but explicitly leaves the decision to local policy ("specific guidance is out of scope"). This SEP specifies comparison instead. The recorded issuer always comes from a metadata document the client has already validated per RFC 8414 §3.3, so a present `iss` can be checked against an authentic baseline; rejection on mismatch remains unconditional, so the only behavioral difference is accepting a response whose `iss` matches that baseline — which is not a relaxation. In practice, authorization servers often begin emitting `iss` before their metadata is updated, and discarding in that window would reject legitimate flows without security benefit.

## Backward Compatibility

The `iss` parameter is additive on the wire. Client validation introduces a behavioral change for hosts whose authorization server advertises `authorization_response_iss_parameter_supported: true` but whose callback handling does not yet pass `iss` to the SDK; those flows will be rejected until the host extracts `iss` from the redirect URI alongside `code`. SDKs are expected to widen callback signatures additively (e.g., an optional `iss` argument) so existing call sites continue to compile. Authorization servers that do not advertise support are unaffected. The accompanying RFC 8414 Section 3.3 metadata-validation requirement restates an existing RFC MUST; clients that were not already enforcing it may surface latent issuer misconfigurations on upgrade.

## Security Implications

This proposal is a mitigation against mix-up attacks; the security considerations for the mechanism itself are documented in [RFC9207 Section 4](https://datatracker.ietf.org/doc/html/rfc9207#section-4). In particular, the mitigation depends on clients establishing the expected issuer before redirecting and on the comparison being an exact simple string comparison. See also the MCP [security best practices](/docs/tutorials/security/security_best_practices).

## Reference Implementation

* Go SDK: [modelcontextprotocol/go-sdk#859](https://github.com/modelcontextprotocol/go-sdk/pull/859)
* TypeScript SDK: [modelcontextprotocol/typescript-sdk#1957](https://github.com/modelcontextprotocol/typescript-sdk/pull/1957)

Both record the expected issuer before redirect and compare any received `iss`, rejecting on absence only when the server advertises support.

***

### Acknowledgments

Thanks to Sam Morrow, Max Gerber, Aaron Parecki, Stephen Halter, Nate Barbettini, Karl McGuinness, and Den Delimarsky for reviews and discussion in the Auth Mix-Up Attack Prevention working group.