# SEP-2484: Require Conformance Tests for Standards Track SEPs to Reach Final Status
Source: https://modelcontextprotocol.io/seps/2484-conformance-tests-required-for-final-seps

Require Conformance Tests for Standards Track SEPs to Reach Final Status

Final

Process

> [!NOTE]
>
> This SEP has reached Final status and is preserved as a historical record of
> the design as accepted. Changes made to the protocol after finalization are
> not reflected here. Refer to the [current
> specification](/specification/latest) and its changelog for authoritative
> requirements.

| Field | Value |
| - | - |
| **SEP** | 2484 |
| **Title** | Require Conformance Tests for Standards Track SEPs to Reach Final Status |
| **Status** | Final |
| **Type** | Process |
| **Created** | 2026-03-27 |
| **Author(s)** | Paul Carleton ([@pcarleton](https://github.com/pcarleton)) |
| **Sponsor** | None |
| **PR** | [#2484](https://github.com/modelcontextprotocol/modelcontextprotocol/pull/2484) |

***

## Abstract

This SEP adds a conformance test requirement to the `Accepted → Final` transition for Standards Track SEPs. Before a Standards Track SEP that changes observable protocol behavior can be marked `Final`, a conformance scenario covering its normative requirements must be merged into the conformance repository, accompanied by a structured traceability file mapping each MUST/MUST NOT and SHOULD/SHOULD NOT to a check or a documented exclusion. This keeps the conformance suite synchronized with the specification as it evolves, gives SDK maintainers an executable target for implementation, and makes SEP-1730's tier percentages a meaningful measure of spec coverage. Process and Informational SEPs are exempt, as are Standards Track SEPs with no observable protocol behavior.

## Motivation

### The gap between specification and implementation

The MCP specification is written in English. SDK maintainers translate that English into code, and every translation is an opportunity for drift. SEP-1730 (SDK Tiering) already depends on conformance tests (Tier 1 requires 100% pass rate, Tier 2 requires 80%), but there is no mechanism keeping the suite synchronized with the spec. When a SEP reaches `Final`, SDK maintainers implement from prose and hope they interpreted it the same way every other SDK did. Conformance tests arrive later, if at all, and when they do they sometimes reveal that two "compliant" SDKs disagree.

### Why the existing reference implementation requirement is insufficient

A **reference implementation** proves the feature can be built: one valid interpretation. A **conformance test** defines what every implementation must do: the normative requirements as executable assertions. A TypeScript reference implementation tells a Rust maintainer little about whether their code is correct. A conformance test tells them precisely, and when it doesn't, the disagreement surfaces an ambiguity in the spec itself.

### Keeping the conformance suite alive

The conformance suite is the yardstick SEP-1730's tier percentages measure against. If it falls behind, an SDK could be "100% compliant" while missing major specification features. Tying tests to the SEP lifecycle creates a forcing function: the suite grows exactly as fast as the spec does.

## Specification

### Scope

This requirement applies **only** to Standards Track SEPs that introduce or modify **observable protocol behavior**: behavior a conformant peer can detect by inspecting messages on the wire, transport-observable side effects (HTTP status codes, headers, connection lifecycle, OAuth redirects), or process-observable side effects for local transports (stdio stream content, exit codes).

The following are **exempt**:

* **Process SEPs** (governance, workflow, community structure)
* **Informational SEPs** (guidelines, best practices without normative force)
* **Standards Track SEPs with no observable protocol behavior**, for example:
  * Documentation-only clarifications of existing behavior
  * Schema annotations that do not change validation or runtime behavior
  * Security recommendations describing implementation hardening rather than wire-level requirements

The conformance suite itself is not restricted to official SDKs. Any implementation (official SDK, community SDK, or custom deployment) may run it and report a compliance percentage.

### The requirement

For a Standards Track SEP in scope to transition from `Accepted` to `Final`:

1. **A conformance scenario** tagged with the SEP number is merged into the conformance repository, targeting the conformance repository's draft spec-version tag for the upcoming release.
2. **A traceability file** accompanies the scenario. See below.
3. **The scenario passes** against the SEP's reference implementation.

When that spec version is released, the scenario's spec-version tag is updated from the draft tag to the dated version as part of the normal release process. The conformance harness and the SDK under test must both recognize the draft tag as a negotiable protocol version so that the new requirements are actually exercised.

### Traceability file

The traceability file is a structured file (`sep-NNNN.yaml`) in the conformance repository. It maps each normative requirement in the SEP's Specification section to the check that exercises it, or documents why it is excluded:

```yaml theme={null}
sep: 1234
spec_url: https://modelcontextprotocol.io/specification/draft/section#anchor
requirements:
  - check: sep-1234-foo-present
    text: "MUST include `foo` in the response"
  - check: sep-1234-bar-absent
    text: "MUST NOT send `bar` before initialization"
  - check: sep-1234-qux-present
    text: "SHOULD include `qux` when available"
  - check: sep-1234-baz-rejected
    text: "MUST reject requests with invalid `baz`"

  - text: "MUST retry on 503"
    excluded: "Requires fault injection; not currently supported by framework"
    issue: https://github.com/modelcontextprotocol/conformance/issues/N
  - text: "MUST be rendered in a monospace font"
    excluded: "Client rendering; not observable at the protocol level"
```

Structured data lets tooling link check failures back to spec sections and lets the conformance CLI report coverage per SEP.

Exclusions come in two flavors. **Framework gaps** (the behavior is observable but the framework can't express it yet) should link a tracking `issue`. **Not protocol-observable** (the requirement governs client rendering, implementation internals, or similar) needs only the `excluded` reason. A SEP whose requirements are all the second kind is exempt and doesn't need a scenario at all.

The sponsor verifies the traceability file is complete: every MUST, MUST NOT, SHOULD, and SHOULD NOT (and RFC 2119 equivalents: SHALL, REQUIRED, RECOMMENDED) in the SEP's Specification section has a row. Checks for SHOULD-level requirements report as warnings rather than failures. MAY requirements do not need rows. The sponsor does not review test code; that is the conformance repository's normal PR review. What counts as a normative requirement is the sponsor's call.

### Who writes the tests

The **sponsor** is responsible for ensuring a conformance scenario is written. Scenarios are authored in TypeScript; contributors unfamiliar with the conformance repository should start with its [CONTRIBUTING guide](https://github.com/modelcontextprotocol/conformance/blob/main/CONTRIBUTING.md). In practice the SEP author is often best positioned, since writing the test surfaces ambiguities in the normative language that are cheaper to fix before `Final` than after.

### Specification text is authoritative

Conformance tests are derived from and **subordinate to** the specification text. Where a test and the spec disagree, the spec is authoritative and the test is a bug.

### Conformance test disputes

If an implementer believes a merged conformance test contradicts the spec, they open an issue in the conformance repository citing the specific spec text. A test is considered disputed once a conformance maintainer applies the `disputed` label; disputed tests do not affect SEP-1730 tier assessments until resolved.

Most disputes resolve through normal issue triage: the test is fixed, the spec is clarified, or the dispute is closed with rationale. If the disagreement is fundamental (the disputing party and the conformance maintainers cannot agree on what the spec means), either party may escalate unilaterally to Core Maintainers for a ruling, though joint escalation is preferred since the goal is to resolve ambiguity rather than win an argument. The same escalation path is available to a sponsor if a scenario PR is blocked on non-technical grounds.

### Test stability and tiering

SEP-1730 tier assessments are run against a **pinned conformance release version**, not the tip of the conformance repository. New checks added to a SEP's scenario after the SEP is `Final` (whether additional edge cases or coverage of previously-excluded requirements) land in the conformance repository's main branch but only affect tier percentages when the next tiering assessment adopts a newer conformance release.

This means SDK maintainers have a stable target between tiering waves, and the conformance suite can evolve continuously without surprise regressions in tier status.

### Sponsor responsibilities

SEP-1850 makes the sponsor responsible for tracking reference implementation progress before marking a SEP as `Final`. This SEP extends that responsibility: for Standards Track SEPs in scope, the sponsor also confirms that a conformance scenario tagged with the SEP number is merged with a complete traceability file, or that an exemption is documented in the SEP.

### Relationship to SEP-1730 (SDK Tiering)

This SEP strengthens SEP-1730's foundation without changing its tier definitions or thresholds. Tier assessments use pinned conformance releases, so new checks do not retroactively affect tier status. Disputed tests do not count toward tier percentages until resolved.

Scenario contributions covering existing spec behavior (not tied to a new SEP) remain welcome and are not required to carry a traceability file.

### Relationship to SEP-1627 (Conformance Testing)

This SEP **supersedes** SEP-1627 by accepting the conformance repository as the canonical home for conformance tests and formalizing its role in the SEP lifecycle. SEP-1627's golden-trace approach was not carried forward; the scenario-and-checks model trades language-neutral fixtures for runtime expressiveness. SEP-1627's protocol-debugger ideas remain valuable future work.

## Rationale

### Why gate `Final` rather than `Accepted`?

Gating `Accepted` would require tests before Core Maintainers have agreed the feature belongs in the spec, wasting effort on rejected SEPs.

That said, writing a conformance test *during* SEP drafting is often valuable: it forces precision in MUST/MUST NOT language and surfaces edge cases the prose glosses over. Authors are **encouraged** to draft a conformance scenario before Core Maintainer review, especially for SEPs with complex behavioral requirements. It is not required, because small SEPs may not justify the upfront effort, and a rejected SEP's test is wasted work.

Gating `Final` places the hard requirement where the reference implementation requirement already sits: the SEP has consensus, and the remaining work is implementation.

### Why a traceability file?

Without a defined coverage bar, "has a conformance test" would be relitigated on every SEP: does one check suffice, or must every MUST be covered? The traceability file makes coverage auditable: every normative statement has a row, and every row is either a check or a documented exclusion. "Sufficient" becomes "the file is complete."

The file also makes gaps visible. A SEP with ten MUSTs and eight exclusions is a signal: either the SEP is genuinely hard to test (the tracking issues say why) or the test author stopped early (the sponsor should push back).

### Why put the authorship obligation on the sponsor?

The sponsor already shepherds the SEP through review, tracks the reference implementation, and manages status transitions. Adding "ensure a conformance test is written" is a small marginal addition to an existing role, with a clear owner.

### Alternatives considered

**Require conformance tests in the SEP PR itself.** Rejected: couples two independent review processes with different maintainers and CI.

**Gate only "major" SEPs.** Rejected: "major" is subjective. The observable-behavior scope is objective: either a conformant peer can detect the change, or it cannot.

**Make conformance maintainers the sufficiency judges.** Rejected: concentrates veto power in a group not elected to approve spec changes. The traceability-file model lets the sponsor verify completeness without reading test code.

## Backward Compatibility

This SEP is **not retroactive**. SEPs that reached `Final` before this SEP takes effect are not required to add conformance tests, though contributions are welcome.

## Security Implications

None directly. Conformance tests that exercise security-relevant behavior (auth flows, input validation, transport security) improve the ecosystem's security posture by catching regressions, but this SEP does not mandate security-specific coverage beyond what the underlying SEP's MUSTs require.

## Reference Implementation

The conformance repository already demonstrates the scenario-tagging pattern this SEP formalizes:

* [`JsonSchema2020_12Scenario`](https://github.com/modelcontextprotocol/conformance/blob/main/src/scenarios/server/json-schema-2020-12.ts) — SEP-1613
* [`ElicitationDefaultsScenario`](https://github.com/modelcontextprotocol/conformance/blob/main/src/scenarios/server/elicitation-defaults.ts) — SEP-1034
* [`ServerSSEPollingScenario`](https://github.com/modelcontextprotocol/conformance/blob/main/src/scenarios/server/sse-polling.ts) — SEP-1699
* [`ElicitationEnumsScenario`](https://github.com/modelcontextprotocol/conformance/blob/main/src/scenarios/server/elicitation-enums.ts) — SEP-1330

The structured traceability file format and the scenario scaffolding tool (`npx @modelcontextprotocol/conformance new-scenario --sep <number>`) will be added to the conformance repository before this SEP reaches `Final`.

The process change is implemented by updating `docs/community/sep-guidelines.mdx` to add the conformance check to the `Accepted → Final` transition (see the accompanying changes in this PR).

## Prerequisites for Final status

Before this SEP itself can be marked `Final`, the following conformance-repository work must be complete:

* Structured traceability file format (`sep-NNNN.yaml`) and schema
* Scenario scaffolding tool
* Conformance harness supports a draft spec-version tag as a negotiable protocol version
* `MAINTAINERS.md` published and the repository listed in MCP governance documentation

These are this SEP's own reference implementation checklist, not ongoing process requirements.