# SEP-2549: TTL for List Results
Source: https://modelcontextprotocol.io/seps/2549-TTL-for-list-results

TTL for List Results

Final

Standards Track

> [!NOTE]
>
> This SEP has reached Final status and is preserved as a historical record of
> the design as accepted. Changes made to the protocol after finalization are
> not reflected here. Refer to the [current
> specification](/specification/latest) and its changelog for authoritative
> requirements.

| Field | Value |
| - | - |
| **SEP** | 2549 |
| **Title** | TTL for List Results |
| **Status** | Final |
| **Type** | Standards Track |
| **Created** | 2026-04-09 |
| **Author(s)** | Caitie McCaffrey ([@CaitieM20](https://github.com/CaitieM20)) |
| **Sponsor** | [@CaitieM20](https://github.com/CaitieM20) |
| **PR** | [#2549](https://github.com/modelcontextprotocol/modelcontextprotocol/pull/2549) |

***

## Abstract

This SEP proposes adding fields to support caching result objects returned by `tools/list`, `prompts/list`, `resources/list`, `resources/read`, and `resources/templates/list`. Two fields will be added `ttlMs` and `cacheScope`. The TTL tells clients how long the response may be considered fresh before re-fetching. This allows clients to cache feature lists and reduce reliance on server-push notifications while remaining fully backward compatible. The `cacheScope` field controls who may cache a response. TTL supplements rather than replaces the existing notification mechanism — both can coexist.

## Motivation

Today, MCP clients discover server features by invoking methods on the server. These calls return the current set of features. To learn about changes, clients rely on push notifications from the server. The below table maps the Server Method to Notification Type.

| Server Methods | Notification Type |
| - | - |
| `tools/list` | `notifications/tools/list_changed` |
| `prompts/list` | `notifications/prompts/list_changed` |
| `resources/list` | `notifications/resources/list_changed` |
| `resources/templates/list` | `notifications/resources/list_changed` |
| `resources/read` | `notifications/resources/updated` |

This approach has several limitations:

1. **HTTP-based transports require SSE Streams**: Many clients and servers have challenges supporting long lived SSE streams which are necessary for notifications. The goal is to make SSE streams an optional optimization, but support protocol functionality without them. A TTL allows clients to poll on a predictable schedule without relying on server-push notifications.

2. **Implementation complexity**: Both clients and servers must implement notification subscription and delivery infrastructure. Many simple servers have feature lists that change infrequently (or never), yet must still support the notification machinery if they want clients to stay current.

3. **No freshness signal**: Even clients that can receive notifications have no indication of how "stable" a list is. A server whose tool list changes once a day and one whose list changes every second look identical to the client — both simply send notifications when changes occur. A TTL provides an explicit freshness hint.

4. **Alignment with web standards**: HTTP caching (`Cache-Control: max-age`) and DNS TTLs have long demonstrated that time-based freshness hints are a simple, well-understood mechanism for reducing unnecessary refetches. MCP can benefit from the same pattern.

Adding a TTL field to list responses solves all of these problems with a minimal, backward-compatible protocol change.

## Specification

### New interface: `CacheableResult`

A new `CacheableResult` interface is introduced as a standalone type extending `Result`. It owns the `ttlMs` and `cacheScope` fields.

#### Schema change (TypeScript)

```typescript theme={null}
/**
 * A result that supports a time-to-live (TTL) hint for client-side caching.
 *
 * @internal
 */
export interface CacheableResult extends Result {
  /**
   * A hint from the server indicating how long (in milliseconds) the
   * client MAY cache this response before re-fetching. Semantics are
   * analogous to HTTP Cache-Control max-age.
   *
   * - If 0, The response SHOULD be considered immediately stale, The client
   *   MAY re-fetch every time the result is needed.
   * - If positive, the client SHOULD consider the result fresh for this many
   *   milliseconds after receiving the response.
   */
  ttlMs: number & { readonly minimum: 0 };

  /**
   * Indicates the intended scope of the cached response, analogous to HTTP
   * Cache-Control: public vs Cache-Control: private.
   *
   * - "public": Any client or intermediary (e.g., shared gateway, proxy)
   *   MAY cache the response and serve it to any user.
   * - "private": Only the requesting user's client MAY cache the response.
   *   Shared caches (e.g., multi-tenant gateways) MUST NOT serve a cached
   *   copy to a different user.
   *
   * Defaults to "public" if absent.
   */
  cacheScope: "public" | "private";
}
```

### Semantics

A TTL is a freshness estimate, not a guarantee. Servers MAY change the underlying list before the TTL expires; servers that do so and have advertised listChanged SHOULD send the corresponding notification.

Servers MUST provide a `ttlMs` on `Results` returned by `tools/list`, `prompts/list`, `resources/list`, `resources/read`, and `resources/templates/list`.

`ttlMs` MUST be >= 0. If a server returns a negative value, clients SHOULD ignore it and treat it as 0 (immediately stale).

| Condition | Client behavior |
| - | - |
| `ttlMs` = 0 | The response SHOULD be considered immediately stale, The Client MAY re-fetch every time the result is needed. |
| `ttlMs` > 0 | Client SHOULD consider the response fresh for `ttlMs` milliseconds from receipt. |
| Relevant notification received while TTL is active | The notification invalidates the cached response. Client SHOULD re-fetch regardless of remaining TTL. |
| `cacheScope` = `"public"` | Any client or shared intermediary (gateway, proxy) MAY cache and serve the response to any user. |
| `cacheScope` = `"private"` | Only the requesting user's client MAY cache. Shared caches MUST NOT serve a cached copy to a different user. |

#### Freshness calculation

A client records the local time at which the response was received (`t_received`). The response is considered **fresh** while `now < t_received + ttlMs`. Once the TTL expires the response is **stale** and the client SHOULD re-fetch on next access.

Clients SHOULD NOT treat TTL as a polling interval that triggers automatic background refetches. The TTL is a **freshness hint**: the client checks freshness when it needs the list, and re-fetches only if stale. Implementations that do choose to poll SHOULD apply jitter and backoff.

Clients MAY re-fetch if they have reason to believe the data has changed, even if the TTL has not yet expired. Examples include receiving an unexpected error on a tool call indicating that the the method was not found or the parameters were invalid.

Clients MAY serve stale responses if errors occur in re-fetching results(e.g., network issues, server downtime). The TTL is a hint for how long the client can safely rely on the data, but real-world conditions may require flexibility.

### Cache scope

The `cacheScope` field controls who may cache a response:

* **`"public"`**: The response does not contain user-specific data. Any client, shared gateway, or caching proxy MAY store and serve the cached response to any user. This is appropriate for lists of tools, prompts, and resource templates that are identical for all users.
* **`"private"`**: The response contains user-specific data. Only the requesting user's client MAY cache it. Shared caches (e.g., multi-tenant API gateways) MUST NOT serve a `"private"` cached response to a different user. This is appropriate for `resources/read` results that depend on the authenticated user, or for filtered list results that vary per user.

This design mirrors HTTP `Cache-Control: public` vs `Cache-Control: private`, applying the same well-understood semantics at the MCP protocol level.

### Interaction with notifications

TTL and server-push notifications are complementary:

* A server MAY provide `ttlMs` without advertising `listChanged: true` in its capabilities. In this case the client relies entirely on TTL.
* A server MAY advertise `listChanged: true` **and** provide `ttlMs`. In this case the client can use the TTL to avoid unnecessary refetches between notifications, and the notification acts as an immediate invalidation signal.

```mermaid theme={null}
sequenceDiagram
    participant C as Client
    participant S as Server

    C->>S: tools/list
    S-->>C: { tools: [...], ttlMs: 300000 }
    Note over C: Cache response, fresh for 5 min

    Note over C: 2 minutes later...
    C->>C: Need tools list → cache still fresh, use cached

    Note over C: 3 minutes later (TTL expired)...
    C->>C: Need tools list → cache stale
    C->>S: tools/list
    S-->>C: { tools: [...], ttlMs: 300000 }

    Note over S: Tools change before TTL expires
    S-->>C: notifications/tools/list_changed
    Note over C: Invalidate cache immediately
    C->>S: tools/list
    S-->>C: { tools: [...], ttlMs: 300000 }
```

### Interaction with pagination

When a list result is paginated (includes `nextCursor`), each page is an independently cacheable response — consistent with how HTTP `Cache-Control` treats paginated resources. Specifically:

* Each page response carries its own `ttlMs` value. The freshness clock for each page starts at the time that page was received.
* Servers MAY return different `ttlMs` values on different pages (e.g., a longer TTL for early pages of a stable list, a shorter TTL for the final page).
* There is no cross-page consistency guarantee. If the underlying data changes between page fetches, clients may observe duplicates or gaps — the same trade-off that applies to HTTP paginated APIs.
* Clients that require a consistent snapshot of the full list SHOULD re-fetch from the beginning (without a cursor).
* If a cursor becomes invalid (e.g., the server returns an error for a previously valid cursor), the client SHOULD discard all cached pages and re-fetch from the beginning.

Servers MUST apply the same cacheScope to all response pages for a given list request. For example, if the first page of a `tools/list` response has `cacheScope: "private"`, all subsequent pages for that request MUST also be treated as `"private"`.

### Error handling

* For backwards compatibility, If `ttlMs` is missing, clients SHOULD assume a default `ttlMs` of `0` (immediately stale) and rely on their own caching heuristics or notifications.
* If `ttlMs` is present but is a negative integer, the client SHOULD ignore it and behave as if it were 0 (immediately stale).

## Rationale

### Why not replace `list_changed` notifications?

Notifications provide immediate invalidation which is valuable for long-lived connections. TTL provides a complementary mechanism optimized for stateless transports and for reducing unnecessary polling. Both mechanisms serve different use cases and coexist naturally.

### Why integer milliseconds for TTL?

We chose integer milliseconds over seconds as we want one unit for ttl across the MCP protocol. Tasks has uses cases for sub-second TTLs, and using milliseconds allows for a consistent representation across all TTLs in MCP.

Many existing systems use integer seconds for TTLs, but some (e.g., gRPC retry pushback) use milliseconds. The key is to choose a single, consistent unit for all TTLs in MCP. Integer milliseconds provides the necessary precision while remaining simple to implement and understand.

| System | Mechanism | Notes |
| - | - | - |
| HTTP `Cache-Control: max-age` | Integer seconds | The most widely deployed freshness hint in web infrastructure |
| DNS TTL | Integer seconds | Controls how long resolvers cache DNS records |
| GraphQL `@cacheControl` | `maxAge` integer secs | Per-field cache hints in GraphQL responses |
| gRPC `grpc-retry-pushback-ms` | Milliseconds | Server-provided retry hint (different use case, similar pattern) |

### Why not use HTTP caching directly?

MCP is transport-agnostic. While HTTP-based transports could theoretically use `Cache-Control` headers, MCP also operates over stdio, and supports pluggable transports where HTTP headers may not be available. Embedding the TTL in the JSON response body ensures it works uniformly across all transports.

## Backward Compatibility

* Existing servers that do not provide it continue to work unchanged. If a `ttlMs` field is missing, clients SHOULD assume a default ttlMs of 0 (immediately stale) and rely on their own caching heuristics or notifications, which is the current behavior.
* Existing clients that do not understand the field will ignore it, as MCP result objects permit additional properties via `[key: string]: unknown` on the `Result` base type.
* `cacheScope` is required because there is no safe default for older servers. The server must explicitly declare the intended cache scope to prevent unintended caching of user-specific data.
* No existing fields or behaviors are modified or removed.
* No capability negotiation is required.
* SDK Maintainers can choose to add defaults for ttl and cacheScope in their SDKs to simplify adoption, but this is not required for compliance.

## Reference Implementation

*No reference implementation yet.*

***

## Security Implications

A misconfigured or malicious server could set an excessively long TTL, causing clients to cache stale data for longer than desired. However, since the TTL is a hint and clients can choose to ignore it or re-fetch if they suspect changes, the security risk is minimal. Clients should be designed to handle unexpected TTL values gracefully.