# SEP-2567: Sessionless MCP via Explicit State Handles
Source: https://modelcontextprotocol.io/seps/2567-sessionless-mcp

Sessionless MCP via Explicit State Handles

Final

Standards Track

> [!NOTE]
>
> This SEP has reached Final status and is preserved as a historical record of
> the design as accepted. Changes made to the protocol after finalization are
> not reflected here. Refer to the [current
> specification](/specification/latest) and its changelog for authoritative
> requirements.

| Field | Value |
| - | - |
| **SEP** | 2567 |
| **Title** | Sessionless MCP via Explicit State Handles |
| **Status** | Final |
| **Type** | Standards Track |
| **Created** | 2026-03-11 |
| **Author(s)** | Peter Alexander ([@pja-ant](https://github.com/pja-ant)) |
| **Sponsor** | Peter Alexander ([@pja-ant](https://github.com/pja-ant)) |
| **PR** | [#2567](https://github.com/modelcontextprotocol/modelcontextprotocol/pull/2567) |

***

## Abstract

This proposal removes the protocol-level session concept from MCP, replacing implicit session-scoped state with explicit, server-minted state handles that the model carries and threads through subsequent calls. [SEP-2575] removes the `initialize` handshake and carries protocol version and capabilities per-request; this proposal is the complementary change that removes sessions and the `Mcp-Session-Id` header. Together they make MCP stateless at the protocol layer.

After more than a year in the spec, sessions have not converged on a consistent meaning across clients: some scope them per tool call, some per application launch, some per page load, and almost none resume them. A server author cannot predict what scope or lifetime a session will have when their server is connected to an arbitrary client, which has made the session unreliable as a container for application state. This proposal holds that application state can be served by explicit identifiers, and that the session abstraction adds constraints (fixed cardinality, undefined lifetime, uncacheable list endpoints across session boundaries) without corresponding benefit.

Under this proposal, a server that currently scopes a shopping cart (for example) to the session instead exposes a tool `create_basket()` that returns a `basket_id` and threads that ID through subsequent tool calls, e.g. `add_item(basket_id, ...)`. The model decides what is shared and what is isolated; list endpoints become cacheable across what used to be session boundaries; and agent orchestrators can freely share or not share application state as needed. Explicit state handles are not a new protocol construct — there is no schema or wire format for them. They are a tool-design pattern; the protocol change is the removal of sessions, which leaves handles as the way to express cross-call state.

[SEP-2575]: https://github.com/modelcontextprotocol/modelcontextprotocol/pull/2575

[SEP-2322]: https://github.com/modelcontextprotocol/modelcontextprotocol/pull/2322

[SEP-2549]: https://github.com/modelcontextprotocol/modelcontextprotocol/pull/2549

## Motivation

### What sessions scope today

The current spec is imprecise about which behaviors are session-bound, but in practice five categories of things attach to a session's lifetime:

1. **Negotiated capabilities and protocol version.** The result of `initialize` — which protocol version is in use and which optional capabilities each side supports — is established once per session and assumed for its duration. [SEP-2575] resolves this by removing `initialize` and carrying version/capability information per-request, so this proposal treats it as already addressed.

2. **Elicitation and sampling intermediate state.** When a tool call triggers an `elicitation/create` or `sampling/createMessage` round-trip, the server has to correlate the eventual response with the original in-flight tool call — state that today lives implicitly in the session. [SEP-2322] (Multi Round-Trip Requests) resolves this by carrying the correlation state explicitly through the request/response cycle, so this proposal treats it as already addressed.

3. **Application state.** The canonical example is a shopping cart: `add_item()`, `add_item()`, `checkout()`, with the cart existing implicitly per-session. This generalizes to any stateful workflow — a Playwright browser instance, a database transaction, an open file descriptor.

4. **Mutable list endpoints.** `tools/list` (and `resources/list`, `prompts/list`) can legally return different results over a session's lifetime. For example, a database server could expose a `connect_database` tool that, once called, makes `query` and `list_tables` appear in subsequent `tools/list` results.

5. **Resource subscriptions.** Subscription lifetime is tied to session lifetime. ([SEP-2575] introduces `messages/listen` as the delivery channel for server-to-client notifications; subscription lifetime under that model is not re-examined here.)

With (1), (2), and (5) handled by other SEPs, this proposal addresses (3) and (4).

### Problems with session scoping

The issues below apply whether sessions are mandatory (the current spec) or made optional.

#### Session lifetime is undefined, and servers can't design around it

The spec does not say when a session begins or ends, because it depends on the host application. In practice, deployed clients vary widely and few scope sessions to a conversation: ChatGPT creates a fresh session for every individual tool call, and Claude.ai did the same until recently;[^per-call] most desktop and IDE clients create one at application launch and keep it for the process lifetime; web clients typically create one per page load. Almost no clients resume a prior session after a disconnect or restart, and on the server side the reference TypeScript SDK provides no public API for reconstructing a session on a different node, so multi-node deployments cannot honor resumption even when a client attempts it.[^ts-sdk-resume] A subagent might share its parent's session or get its own — there is no convention.

[^per-call]: [microsoft/playwright-mcp#1045](https://github.com/microsoft/playwright-mcp/issues/1045), Sep 2025 — server author reports both ChatGPT and Claude.ai closing the session after each tool call, dropping browser state; ["Connector tool calls generating fresh MCP session each invocation"](https://community.openai.com/t/connector-tool-calls-generating-fresh-mcp-session-each-invocation/1364975), OpenAI Developer Community, Nov 2025.

[^ts-sdk-resume]: [modelcontextprotocol/typescript-sdk#1658](https://github.com/modelcontextprotocol/typescript-sdk/issues/1658), Mar 2026 — `StreamableHTTPServerTransport` stores session state in private instance fields with no API to rehydrate from external storage.

This matters because server authors are the ones deciding what to scope to the session, and they need to know what a session corresponds to in order to do that correctly. A Playwright server that ties a browser instance to the session needs to know whether that means one user turn, one agent process, or one long-lived chat. The spec does not specify this and different hosts give different answers, so the server is designing against an abstraction whose semantics it does not control.

The practical consequence is that session-scoped application state often does not survive. Against a per-tool-call client it is destroyed before the next call; against a per-app-launch client it is shared across every conversation in the window and then lost on restart; against any client that does not resume, it is gone when the app restarts. Servers that appear to be using session state successfully are usually stdio servers relying on process lifetime, which is a property of the transport rather than the protocol.

#### List endpoints cannot be cached across sessions

Because `tools/list` may be session-dependent, a client cannot assume a result fetched in one session is valid in the next. Every new session must re-fetch, even when the server's tool set is fixed at build time and never changes, which is the common case.

The Python SDK's own design issue for client-side list caching lists "what is the cache key — per-session or per-server-URL?" as an open question,[^py-sdk-cache] and gateway implementers have shipped per-session caching specifically because they could not assume cross-session validity from the spec.[^agentgateway-cache] Every list endpoint must be treated as potentially session-scoped, so each must be re-fetched per session to be safe.

[^py-sdk-cache]: [modelcontextprotocol/python-sdk#2108](https://github.com/modelcontextprotocol/python-sdk/issues/2108), Feb 2026.

[^agentgateway-cache]: [agentgateway/agentgateway#1510](https://github.com/agentgateway/agentgateway/issues/1510), Apr 2026.

For hosts that regularly spawn subagents, this is a multiplier on the hot path. The possibility that a server is session-scoped forces `O(subagents × servers)` calls to `tools/list`: every subagent, for every server, every time, even if the underlying tool set has not changed since the orchestrator first connected. The client cannot skip the call because it cannot know in advance which servers are session-scoped. For an orchestrator spawning many short-lived subagents, this overhead can exceed the protocol traffic of the actual tool calls. Under this proposal the same workload is `O(servers)`: the orchestrator fetches each list once and every subagent reuses the cached result.

If list endpoints were a function only of the server deployment and the authenticated principal, clients could cache them and invalidate on an explicit signal. [SEP-2549] specifies such a signal (a server-advertised TTL plus `notifications/*/list_changed`), but its caching model is only sound if the list does not also vary per session. Removing sessions makes that model safe; a subagent can then inherit its parent's cached lists at zero cost.

#### Cardinality is fixed at one per session

Session state has a cardinality of exactly one per session. The model gets one cart, one browser, one of whatever the server scopes to the session; it cannot have two, and it cannot have zero.

This is a problem when different pieces of state need different scopes. Consider an orchestrator that spawns several subagents to independently research products to buy. The subagents should add to the same shopping cart (they are collaborating on one order) but each needs its own browser state (they are browsing different sites in parallel).

No session boundary satisfies both:

| Session model | Cart (want: shared) | Browser (want: isolated) |
| - | :-: | :-: |
| Subagents share parent's | ✓ shared | ✗ shared (clobbers) |
| Subagents get their own | ✗ isolated | ✓ isolated |

With explicit IDs the orchestrator calls `create_basket()` once, passes the resulting `basket_id` to each subagent, and each subagent separately calls `create_browser()` for its own `browser_id`. The model decides what is shared and what is isolated per piece of state, rather than having one scope imposed on everything.

The same lack of an identifier also means session state is not addressable from outside the session that created it. A cart created in one chat is invisible to another chat; if a user wants to resume work in a new conversation, hand something off to a different agent, or share state with a colleague, the session model provides nothing to refer to it by. An explicit `basket_id` can be passed to any of those.

## Specification

### Summary of changes

1. **Remove the session concept from the protocol.** The `Mcp-Session-Id` header is removed and the spec language describing session lifecycle and session-scoped behavior is deleted. The protocol is sessionless at every layer. ([SEP-2575] removes the `initialize` handshake but explicitly defers session removal to this proposal.)

2. **List endpoints are session-independent.** With no session, the results of `tools/list`, `resources/list`, and `prompts/list` have no per-session or per-connection scope to depend on. Lists can still change for other reasons (server deployment, auth changes); caching and invalidation mechanics for those are specified separately in [SEP-2549].

3. **Stateful workflows use explicit handles.** With sessions gone, servers that need to maintain state across tool calls do so by returning an identifier from a creation tool and accepting it as a parameter on subsequent calls.

That third point is **not a protocol change**. There is no `handles/*` method, no handle type in the schema, no wire-level concept of a handle at all. From the protocol's perspective a handle is a string in a tool result and a string in a tool argument, indistinguishable from any other tool data. "Explicit state handles" is a tool-design pattern that the spec documents and recommends — in the same way it might document pagination or error-message conventions — not something it implements. The normative content of this SEP is the removal in (1); (2) follows from it, and (3) is the guidance that fills the gap.

### Explicit state handles

#### Pattern

Where a server would previously have relied on implicit session-scoped state — `add_item` calls operating on a per-session cart — it instead exposes an explicit creation tool that returns a handle:

```jsonc theme={null}
// → tools/call
{ "name": "create_basket", "arguments": {} }

// ← result
{ "content": [{ "type": "text", "text": "Created basket bsk_a1b2c3" }],
  "structuredContent": { "basket_id": "bsk_a1b2c3" } }
```

The model then threads that handle through subsequent calls as an ordinary argument:

```jsonc theme={null}
// → tools/call
{ "name": "add_item",
  "arguments": { "basket_id": "bsk_a1b2c3", "sku": "shoes" } }

// ← result
{ "content": [{ "type": "text", "text": "Added shoes to bsk_a1b2c3 (1 item)" }] }

// → tools/call
{ "name": "checkout",
  "arguments": { "basket_id": "bsk_a1b2c3" } }
```

Nothing here is a protocol extension: `basket_id` is an ordinary string field in `structuredContent` and an ordinary string argument to subsequent tools. This pattern is already the norm in widely-deployed remote MCP servers that manage durable resources:

| Server (official, remote) | Create tool → returned ID | Operate tools taking that ID |
| - | - | - |
| [Linear](https://linear.app/docs/mcp) | `create_issue` → issue id | `get_issue`, `update_issue`, `create_comment` |
| [Notion](https://developers.notion.com/docs/mcp) | `notion-create-pages` → page id | `notion-update-page`, `notion-move-pages` |
| [GitHub](https://github.com/github/github-mcp-server#tools) | `create_pull_request` → PR number | `pull_request_read`, `update_pull_request`, `merge_pull_request` |
| [Stripe](https://docs.stripe.com/mcp) | `create_customer` → customer id | `create_invoice`, `list_subscriptions` |

The approach can be adopted for less-persistent objects (a browser context, an in-progress cart) by giving the created object a limited lifetime, and/or limiting its discoverability to the principal that created it. The server owns the state, the client holds a name for it, and authorization is checked on every call.

#### Guidance for servers

None of the following is normative. Handles are a tool-design pattern, not a protocol feature, and servers are free to shape them however fits their domain. The pattern works best when:

* **Handles are opaque.** A handle that encodes internal structure (`cart_user42_2026-03-11`) invites clients to parse it or models to guess it; an opaque handle such as `bsk_a1b2c3` does not.
* **Possession is not authorization (where auth exists).** For authenticated servers, validate `(handle, auth_context)` on every call; handles will end up in chat logs, copy-paste buffers, and subagent prompts. For unauthenticated servers, where the handle is necessarily a bearer token, generate it with at least 128 bits of cryptographically secure entropy and bound its lifetime. See [Security Implications](#security-implications).
* **Durability is documented in the tool description.** Handles outlive connections by design, so "the state lasts until the connection closes" is no longer applicable. Put the policy in the `create_*` tool's description — "returns a basket_id; baskets expire after 24h idle" — so it is visible to the model when it decides to create state. A policy only in server documentation is not visible to the model.
* **Expired handles return useful errors.** When a tool receives a handle for state that has expired or been destroyed, the error should say so — "basket `bsk_a1b2c3` has expired" rather than "invalid argument". A clear expiry error lets the model recover by calling `create_*` again; an opaque error typically leads to retries or failure.
* **Creation takes parameters.** `create_context(cluster="staging")` is preferable to `create_context()` followed by `set_cluster(ctx, "staging")`: one round-trip instead of two, and the state cannot exist half-configured.
* **Cleanup is available.** A `destroy_*(handle)` tool lets models release resources. A `list_*()` tool lets a model recover after losing track of what it created. Neither is required.

#### Guidance for clients

From the client's perspective, a handle is an ordinary string in a tool result. The main client responsibility is ensuring that string survives context compaction; if the conversation is summarized and the handle is in the discarded portion, the state is orphaned. Clients that track tool-call results across compaction boundaries handle this already.

### Session-independent list endpoints

With sessions removed, list endpoints no longer have a session to vary against. This is the only constraint this SEP places on `tools/list`, `resources/list`, and `prompts/list`: there is no longer a per-session or per-connection scope for their results to depend on. This does not preclude varying the list by the authorization presented on the request: credentials are carried on each request, so a server returning different tool sets to different principals or scopes is relying on per-request input, not connection state. Lists can also still change over time for other reasons — a server deploys a new version, a user's plan or granted scopes change — and this SEP does not enumerate or restrict those.

How clients learn that a cached list has gone stale is the subject of [SEP-2549], which defines a server-advertised TTL on list responses and the interaction with `notifications/*/list_changed`. The two SEPs are complementary: this one removes the session as a source of variation, so there is a stable thing to cache; [SEP-2549] specifies how long to cache it and when to invalidate.

One consequence of the constraint above is that servers can no longer mutate list results as a side effect of other requests; the pattern from the Motivation — where calling `connect_database()` makes `query` and `list_tables` appear in subsequent `tools/list` results — is no longer permitted. For the same effect, the server exposes `query` and `list_tables` unconditionally at list time and has them take a `connection_id` argument returned by `connect_database()`. A `query` call without a valid `connection_id` fails with an error directing the model to call `connect_database()` first; the dependency is expressed in the tool's input schema and description rather than in the list result.

### Consequential spec edits

Beyond removing the §Session Management section itself, several other places in the current spec define behavior in terms of session scope and need re-scoping:

* **JSON-RPC request ID uniqueness.** The spec currently requires that a request `id` "MUST NOT have been previously used by the requestor within the same session." The purpose of `id` is for the sender to correlate an incoming response with the request that produced it; the receiver only echoes it. With sessions removed, the constraint is re-scoped accordingly: a sender MUST NOT issue a request whose `id` matches that of another request it has sent and not yet received a response for. This is transport-agnostic, sufficient for correlation under every transport, and is what the TypeScript and Python SDKs already do via a monotonically increasing counter per client object. ([JSON-RPC 2.0 §4](https://www.jsonrpc.org/specification#request_object) itself imposes no uniqueness requirement — it only requires the receiver to echo the `id` — so this remains an MCP-level constraint.)
* **SSE event ID uniqueness.** The spec currently scopes SSE event IDs as "globally unique across all streams within that session." With sessions removed, the constraint is simply that the ID is globally unique across all streams the server manages, so that a `Last-Event-ID` resolves to a single stream. The existing guidance that event IDs encode the originating stream already implies this.
* **Pagination cursor validity.** The spec currently advises clients not to "persist cursors across sessions." With sessions removed, this advice disappears. Cursor stability and snapshot consistency are outside the scope of this proposal.
* **List-endpoint variability.** The `tools/list`, `resources/list`, and `prompts/list` pages each say results "MAY change over the lifetime of the connection." These are re-scoped per [§Session-independent list endpoints](#session-independent-list-endpoints): results MAY change over time but MUST NOT vary per-connection or as a side effect of other requests on the connection.
* **Wording.** A handful of phrases that use "session" descriptively — "stateful session protocol" in the architecture overview, "available during the session" in capability negotiation, "same logical session" in authorization, the elicitation prohibition on associating state "with session IDs alone," and similar — are reworded or removed. These carry no semantic change beyond the session removal itself.

## Rationale

### Why remove sessions rather than just default them off?

[SEP-2575] already addresses making MCP work behind load balancers and without sticky routing by removing the `initialize` handshake. The reasons for also removing sessions, rather than retaining them as an opt-in capability, are:

* **Opt-in sessions still prevent list caching.** A client cannot cache `tools/list` across session boundaries unless it knows the server does not opt into session-scoped mutation, and it cannot know that in advance. The client therefore re-fetches per session per server even though few servers opt in. The `O(subagents × servers)` cost from the Motivation section is caused by sessions being possible, not by sessions being used, so making them optional does not remove it.
* **The primitive influences server design.** Offering session-scoped state in the spec leads server authors to use it for workflows that would be better served by explicit IDs.
* **Fewer primitives reduce implementation surface.** Every protocol concept must be implemented by SDK authors, documented, and learned by new users.

### Expressiveness

A session provides exactly one scope per connection. Explicit IDs provide as many scopes as the model creates, and each can be shared or isolated independently. Anything expressible with a session is expressible with a single ID the model creates at the start of the conversation; the converse does not hold.

### Resumption

Because handles appear in tool results, they are part of the chat transcript. Any client that persists its chats — which is most of them — therefore persists the handles automatically. Reopening a conversation after an app restart, a page reload, or on a different device puts the handle back in front of the model with no additional resumption machinery, and this behavior is consistent across clients. Session-based state, by contrast, requires the client to persist and resend `Mcp-Session-Id` out of band, which (as covered in the Motivation) almost no clients do.

### Anticipated objections

#### Garbage collection

Sessions provide a lifecycle signal — when the session ends, state is freed. Without it, the model might forget to call `destroy_basket()`, and state leaks.

However, sessions do not deliver this reliably in practice. As covered in the Motivation, real clients either never end the session (per-app-launch), end it constantly (per-tool-call), or end it at moments uncorrelated with the conversation (page reload, network blip). Stateless HTTP servers behind load balancers never see a connection-close. Servers already rely on TTL-based expiry today; the session boundary is not what performs cleanup.

Explicit IDs with a documented durability policy ("baskets expire after 24h idle") is the same mechanism, made explicit.

#### Models have to carry the IDs forward

With implicit session state, the server tracks the identifier; with explicit IDs, the model is responsible for threading `basket_abc123` through every relevant call. The failure modes are hallucinating a slightly-wrong ID, or the ID falling out of context when the conversation is compacted.

Models already carry opaque identifiers through conversations routinely — file paths, URLs, commit hashes, PR numbers, UUIDs returned from prior tool calls — and current models do this reliably. Compaction is the harder case, but it affects any long-horizon state: if the compactor drops live tool-call results, the model loses track of what is in the session-scoped cart as well, not just the cart's ID.

#### IDs in chat history

A `basket_id` that can be pasted anywhere could become an unauthenticated capability in the user's chat log.

For authenticated servers, the ID should be a name, with the server checking `(id, auth_context)` on every call. Google Doc IDs sit in URLs and browser history; access is controlled by ACL, not ID secrecy. The same applies here.

For servers without authentication, the ID is necessarily a bearer token — possession is the only thing the server can check. In that case the handle should follow standard practice for unguessable capability tokens: generated from a cryptographically secure random source with at least 128 bits of entropy (e.g. UUIDv4, or 22+ characters of URL-safe base64), never derived from predictable inputs, and given a bounded lifetime. This is the same posture as other ephemeral public IDs in common use — "anyone with the link" share URLs, password-reset tokens, Stripe Checkout session IDs — and carries the same tradeoff: convenient, but anyone who obtains the token has access for its lifetime.

#### Breaking change

Sessions are in the spec today; removing them breaks anyone relying on them.

An automated survey of a 1000-repo random sample of open source MCP servers (classified by per-repo LLM analysis) found:

| Category | Share | Migration |
| - | -: | - |
| No application-level reference to MCP session ID | 90.0% | None |
| `Map<sessionId, Transport>` routing (TS SDK boilerplate) | 3.5% | Removed by a sessionless SDK transport |
| Transport setup only (`sessionIdGenerator`, never read) | 2.8% | Delete one constructor option |
| **Session-keyed application state** | 2.5% | Migrate to explicit handles or auth principal |
| **Proxy / gateway sticky routing** | 0.7% | Needs designed replacement |
| **Auth binding** (JWT claims, PKCE verifier keyed on session) | 0.5% | Replace with server-generated nonce or token subject |

The bolded rows are the repos that use the session ID for application semantics. The hardest-hit category — gateways that spawn one upstream per session — needs a designed replacement rather than a mechanical edit; see [Backward Compatibility](#backward-compatibility).

## Backward Compatibility

This is a **breaking change** for servers that rely on protocol-level session state. The migration path depends on server category:

**Stdio servers using process-lifetime state.** These are the most common stateful servers today. Mechanically they are not broken by this proposal in their default deployment — the process lifetime still exists, and a server that keeps a single in-memory browser instance per process continues to function with a stdio client that spawns one process. However, such servers SHOULD NOT rely on process-lifetime state and SHOULD migrate to explicit handles. Process lifetime has the same undefined-scope problem this SEP removes for HTTP (whether the process corresponds to one conversation, one application launch, or something else is up to the host), and a server that depends on it cannot offer equivalent behavior over HTTP, where there is no process per client. Stdio servers never had `Mcp-Session-Id`, so the header removal itself does not affect them.

**HTTP servers using `Mcp-Session-Id`.** These are less common and must migrate to explicit handles. The migration is mechanical: replace the session-scoped state map with a handle-keyed state map, add a `create_*` tool, add the handle as a parameter to stateful tools.

**Servers using session ID as a telemetry key.** Some servers tag traces, logs, or rate-limit buckets with the session ID to correlate activity within a session. This already worked inconsistently across clients — against per-tool-call clients every event lands in its own bucket, and against clients that don't resume the correlation breaks at every restart. These use cases need to move to a different scoping mechanism, typically the authenticated principal (bearer token subject, API key) or a request-level correlation ID.

**Proxies and gateways using session ID for sticky routing.** Gateways that route by `Mcp-Session-Id` lose their routing key — but they only needed one because their upstreams were stateful. If the upstream is stateless (or migrates to explicit handles, where the state key is in the tool arguments and any replica can serve it from shared storage), the gateway needs no sticky routing at all. The residual case is gateways that bridge HTTP to stdio by spawning one subprocess per session; those need a different correlation key, which is a transport-layer concern (route by authenticated principal, or a cookie / gateway-issued header) rather than something this SEP defines.

**Servers binding auth artifacts to session ID.** A small number of servers store OAuth PKCE verifiers, session→user pinning maps, or JWT claims keyed on the session ID. In the PKCE case the server is already passing a correlation value through the OAuth `state` parameter (the browser callback is not an MCP request and never carried `Mcp-Session-Id`), so the change is to put a server-generated nonce in `state` instead of the session ID. Session→user pinning was a defense against the session-routing/auth decoupling described in [Security Implications](#security-implications) and is not needed once every request is independently authenticated. The migration is mostly mechanical, though worth a review since auth code is involved.

**Clients.** Clients become simpler: they no longer track or resend session identifiers, or need to determine whether a given server is stateful. List-endpoint caching becomes safe.

Rollout is a clean break: sessions are removed in the next spec version, with no deprecation window. Servers that currently rely on session-scoped state stay on the current protocol version until they have migrated to explicit handles. Protocol version negotiation already handles mixed-version deployments — a client that supports both versions speaks the old protocol to an unmigrated server and the new one to everyone else. This avoids shipping a version where clients support both modes simultaneously, which would prevent the caching benefit (a client cannot cache list endpoints if any connected server might be session-scoped).

## Security Implications

### Handle exposure

The main security consideration introduced by this SEP is that handles will end up in places session IDs did not — chat logs, subagent prompts, copy-paste buffers, potentially other users' screens.

This is a change in exposure surface, not a new class of vulnerability. Session IDs are already capability-bearing in practice: the Python SDK's stateful session manager, for example, routes by `Mcp-Session-Id` alone without verifying that the authenticated identity on the request matches the one that created the session, so a leaked session ID allows hijack by any other authenticated principal.[^py-sdk-hijack] The "validate `(id, auth_context)` on every call" guidance below applies equally to today's session IDs and to explicit handles; this SEP makes the requirement more visible because handles are more visible.

[^py-sdk-hijack]: [modelcontextprotocol/python-sdk#2100](https://github.com/modelcontextprotocol/python-sdk/issues/2100).

For authenticated servers, the recommended posture is the same one Google Doc IDs and GitHub PR numbers take: the ID identifies the resource, and the auth context on the request determines access. Servers that validate `(handle, auth_context)` on every call are unaffected by handle exposure.

For unauthenticated servers there is no auth context to check, so the handle is a capability token. These should be generated with at least 128 bits of cryptographically secure entropy, never derived from predictable inputs, and given a bounded lifetime — the same practice as "anyone with the link" share URLs or password-reset tokens. Exposure of such a handle grants access for its lifetime; servers should size that lifetime accordingly.

This is guidance, not a protocol requirement, since the protocol has no handle concept to enforce against.

## Reference Implementation

All official SDKs except PHP already provide a stateless mode, implemented as not generating a session ID (e.g. `sessionIdGenerator: undefined` in the TypeScript SDK, `stateless_http=True` in the Python SDK). This SEP makes that mode the only option for servers speaking the new protocol version. SDKs that support multiple protocol versions retain the session-ID-generating code path for older versions; the change is that it is no longer reachable when the negotiated protocol version is the one this SEP introduces.

## Future Work

This SEP deliberately does not introduce a protocol-level concept of a handle: from the wire's perspective `basket_id` is an ordinary string. A consequence is that nothing marks `basket_id` as a state handle to the client or model — the relationship between `create_basket`'s output and `add_item`'s input is inferred from naming and tool descriptions, not declared.

A follow-up proposal could make that relationship explicit, for example via shared JSON Schema `$defs` referenced across a server's tool input and output schemas, or via a tool annotation that marks a result field as a handle. That would let orchestrators identify which values are live state (for compaction, hand-off, or cleanup purposes) without parsing tool descriptions. It is left out of scope here to keep this SEP to the minimum needed to remove sessions.