# SEP-2575: Make MCP Stateless
Source: https://modelcontextprotocol.io/seps/2575-stateless-mcp

Make MCP Stateless

Final

Standards Track

> [!NOTE]
>
> This SEP has reached Final status and is preserved as a historical record of
> the design as accepted. Changes made to the protocol after finalization are
> not reflected here. Refer to the [current
> specification](/specification/latest) and its changelog for authoritative
> requirements.

| Field | Value |
| - | - |
| **SEP** | 2575 |
| **Title** | Make MCP Stateless |
| **Status** | Final |
| **Type** | Standards Track |
| **Created** | 2025-06-18 |
| **Author(s)** | Jonathan Hefner ([@jonathanhefner](https://github.com/jonathanhefner)), Mark Roth ([@markdroth](https://github.com/markdroth)), Shaun Smith ([@evalstate](https://github.com/evalstate)), Harvey Tuch ([@htuch](https://github.com/htuch)), Kurtis Van Gent ([@kurtisvg](https://github.com/kurtisvg)) |
| **Sponsor** | Kurtis Van Gent ([@kurtisvg](https://github.com/kurtisvg)) |
| **PR** | [#2575](https://github.com/modelcontextprotocol/modelcontextprotocol/pull/2575) |

***

## Abstract

A truly stateless protocol, where every request is self-contained and can be
understood in isolation, is highly desirable for its inherent simplicity,
scalability, and reliability. The current Model Context Protocol (MCP) is not
stateless by default. The specification requires an initialization handshake
that establishes a session state between the client and server, which persists
for the duration of the connection.

This inherent statefulness makes it difficult to run MCP at scale. Placing an
MCP server behind a standard load balancer, for example, is challenging because
a client's session is coupled to the specific server instance holding its state.

This proposal outlines a series of changes to **enable stateless MCP as the
default**, embracing a "pay as you go" model for protocol complexity and state.
Under this model, we provide simple, stateless features by default and only
introduce the overhead of stateful, long-lived connections for cases where that
functionality is actually required.

Specifically, this SEP proposes removing the state-establishing initialization
handshake and replacing it with discrete, stateless alternatives. This initial
step allows each request to be processed independently, simplifying server-side
logic and paving the way for robust, scalable deployments.

## Motivation

The Model Context Protocol (MCP) specification currently mandates a stateful
initialization handshake. This design choice creates significant challenges for
scalability, reliability, and implementation simplicity. This SEP is motivated
by the need to address these shortcomings.

### The Problem with Statefulness

The core issue is that a server must retain session state from previous requests
to understand subsequent ones. This is in direct opposition to the design of
modern, cloud-native systems which favor stateless services for their resilience
and scalability.

1. **Impediment to Scalability:** The most critical issue is the difficulty of
   load balancing stateful MCP. A simple stateless load balancer (e.g., L4/L7
   round-robin) cannot be used, as it would route a client's requests to
   different backend servers, none of which would have the correct session
   state. Operators are forced to implement complex and fragile solutions like
   sticky sessions, which bind a client to a specific server. This complicates
   infrastructure, can lead to uneven load distribution, and makes horizontally
   scaling the service non-trivial.
2. **Poor Resilience and Fault Tolerance:** In a stateful model, if the specific
   server instance handling a client session fails, that session state is lost.
   The client must detect the connection failure, re-establish a connection
   (likely to a new server instance via the load balancer), and perform the
   entire initialization handshake again. This process is disruptive and
   inefficient, adding complexity around "resumability".
3. **Increased Implementation Complexity:** The current model imposes a
   significant burden on developers.
   * **Server-side:** Developers must implement logic to create, manage, and
     eventually garbage-collect per-client session state. This is a common
     source of bugs and memory leaks.
   * **Client-side:** Developers must write complex code to manage a persistent
     connection and handle the inevitable network failures and reconnections,
     including the logic to resynchronize state after a disconnect.

## Design Principles

This proposal establishes a "pay as you go" model for protocol complexity,
guided by the following principles in order of preference:

1. **Prioritize Stateless-ness:** Whenever possible, a request must be
   self-contained, providing all information the server needs to process it
   without relying on state from previous requests.
2. **Prefer State References:** If a fully stateless exchange is not practical,
   references to state should be passed in every request.
3. **Treat Statefulness as a Last Resort:** The complexity of stateful logic and
   long-lived streaming connections should only be accepted when no simpler
   alternative exists to solve a critical use case.

### Transport Consistency

It is critical that these stateless principles are applied consistently across
all transports. Keeping the `stdio` and `http` implementations in sync ensures a
**unified developer experience**, allowing the core protocol semantics to be
learned once and applied everywhere. This consistency simplifies the creation of
transport-agnostic libraries and tooling, and prevents protocol fragmentation
where different transports behave in fundamentally different ways. A single,
coherent protocol model is essential for a healthy ecosystem.

## Specification

### Overview

This specification fundamentally refactors the MCP interaction model to be
**stateless-first**. Currently, MCP requires a mandatory 3-way initialization
handshake before any resources can be exchanged. This handshake negotiates and
establishes several key pieces of information:

1. MCP Protocol Version
2. Server Capabilities and `serverInfo`
3. Client Capabilities and `clientInfo`

The requirement of this initialization handshake **enforces the establishment of
a state** that is expected to persist for subsequent communication between
client and server. Furthermore, by bundling these negotiations into a single
initialization phase, the specification creates an implied link between them,
particularly between the exchange of capabilities and a mandatory connection
lifecycle.

This proposal is to **remove the initialization handshake** and "unbundle" its
functions into discrete, stateless components. We will provide new, more clearly
defined mechanisms for clients and servers to exchange this information without
a mandatory state-creating cycle.

> **Note:** Session management (both transport-level and application-level) is
> addressed separately by [SEP-2322][SEP-2322] and [SEP-2567][SEP-2567]. This
> SEP focuses exclusively on removing the initialization handshake and providing
> stateless alternatives for version negotiation, discovery, and capabilities.

### Protocol Version

To make requests self-contained, metadata previously negotiated during the
handshake must now be included with **every request**.

#### HTTP

For the HTTP transport, protocol version MUST be passed as an **HTTP header**.
The header value MUST match the value provided in the request payload's `_meta`
field; otherwise the server MUST return a `400 Bad Request` (see
[SEP-2243][SEP-2243]).

* `MCP-Protocol-Version: 2025-06-18`
  * **Purpose**: To inform the server which version of the MCP specification the
    client is using for this specific request.
  * **Requirement**: This header is **MANDATORY**. Servers should reject
    requests with a missing or unsupported version.
  * This header MUST match the value provided in the Request as specified below.

#### Per-request Version

The `protocol-version` MUST be embedded directly within the `_meta` field of the
request payload. For HTTP, this \_meta MUST match the associated HTTP header, or
else the server should return a 400 Bad Request.

The following diff illustrates the required changes to `RequestMetaObject`:

```ts theme={null}
export interface RequestMetaObject extends MetaObject {
  progressToken?: ProgressToken;
+ /**
+  * The MCP Protocol Version being used for this request.
+  */
+ "io.modelcontextprotocol/protocolVersion": string;
  // Additional per-request fields (clientInfo, clientCapabilities, logLevel)
  // are introduced in the Per-Request Client Capabilities section below.
}
```

#### Unsupported Protocol Versions

If a server receives a request with a protocol version it does not implement
(whether the version is unknown to the server or is a known version the server
has chosen not to support, such as an experimental or draft version), it MUST
return a JSON-RPC error response. For HTTP, the response status code MUST be
`400 Bad Request`. The error MUST conform to the following structure:

```ts theme={null}
export const UNSUPPORTED_PROTOCOL_VERSION = -32022;

export interface UnsupportedProtocolVersionError extends Omit<
  JSONRPCErrorResponse,
  "error"
> {
  error: Error & {
    code: typeof UNSUPPORTED_PROTOCOL_VERSION;
    data: {
      /**
       * An array of protocol version strings that the server supports.
       */
      supported: string[];
      /**
       * The protocol version that was requested by the client.
       */
      requested: string;
    };
  };
}
```

#### Version Negotiation Flow

Without an initialization handshake, version negotiation happens inline:

1. The client sends a request with its preferred protocol version in the
   `MCP-Protocol-Version` header and `io.modelcontextprotocol/protocolVersion`
   `_meta` field.
2. If the server supports that version, it processes the request normally.
3. If the server does not support the requested version, it returns an
   `UnsupportedProtocolVersionError` containing its list of `supported`
   versions.
4. The client selects a mutually supported version from the list and retries.

Alternatively, a client **MAY** call `server/discover` first to learn the
server's supported versions before sending any other requests.

### Discovery for Server Capabilities

To allow clients to adapt to different server implementations, this
specification introduces a **discovery RPC**. This provides a standard mechanism
for a server to advertise its supported protocol versions and capabilities.

Servers **MUST** implement `server/discover`. Clients **MAY** call it but are
not required to — a client is free to invoke any RPC without first calling the
discovery endpoint. If a client calls an unsupported RPC, the server **MUST**
return a `Method not found` JSON-RPC error (`-32601`). For HTTP, the response
status code MUST be `404 Not Found`.

#### `server/discover` RPC

* **Purpose**: To allow a client to query the server for its supported protocol
  versions, capabilities, and other metadata.

**Request Schema:**

```ts theme={null}
export interface DiscoverRequest extends Request {
  method: "server/discover";
  params?: {};
}
```

**Response Schema:**

```ts theme={null}
export interface DiscoverResult extends Result {
  /**
   * A list of MCP Protocol Version strings that this server supports.
   * The client should choose a version from this list for use in
   * subsequent requests.
   */
  supportedVersions: string[];

  /**
   * An object detailing the capabilities of the server.
   */
  capabilities: ServerCapabilities;

  /**
   * Information about the server software implementation.
   */
  serverInfo: Implementation;

  /**
   * Natural language instructions describing how to use the server and
   * its features. This can be used by clients to improve an LLM's
   * understanding of available tools (e.g., by including it in a system prompt).
   */
  instructions?: string;
}
```

### Per-Request Client Capabilities

To complete the decoupling from the initial handshake, client capabilities are
no longer negotiated once at initialization. Instead, a client **MUST** specify
its capabilities on every request. This ensures the server is always fully
informed about what optional features the client can handle for that specific
transaction. An empty capabilities object means the client supports no optional
capabilities — servers **MUST NOT** infer capabilities from prior requests.

#### Per-Request Metadata Schema

Every request's `_meta` carries a small set of fields that previously lived in
the initialization handshake. The full `RequestMetaObject` shape:

```ts theme={null}
export interface RequestMetaObject extends MetaObject {
  progressToken?: ProgressToken;
  /**
   * The MCP Protocol Version being used for this request.
   */
  "io.modelcontextprotocol/protocolVersion": string;
  /**
   * Identifies the client software.
   */
  "io.modelcontextprotocol/clientInfo": Implementation;
  /**
   * Capabilities of the client for this specific request.
   */
  "io.modelcontextprotocol/clientCapabilities": ClientCapabilities;
  /**
   * The desired log level for this request.
   */
  "io.modelcontextprotocol/logLevel"?: LoggingLevel;
}
```

Field semantics:

* `"io.modelcontextprotocol/protocolVersion"`: `string` — the MCP Protocol
  Version. **Required.** See the Protocol Version section above for negotiation
  details.
* `"io.modelcontextprotocol/clientInfo"`: `Implementation` — identifies the
  client software. **Required.** The `Implementation` schema requires `name` and
  `version`; other fields are optional.
* `"io.modelcontextprotocol/clientCapabilities"`: `ClientCapabilities` — the
  client's capabilities for this request. **Required.**
* `"io.modelcontextprotocol/logLevel"`: `LoggingLevel` — the desired log level
  for this request. **Optional.** If absent, the server **MUST NOT** send any
  log notifications for this request. The client opts in to log messages by
  explicitly setting a level. Replaces the `logging/setLevel` RPC.

Roots are intentionally not included as a per-request `_meta` field. Servers
that need the client's roots **MUST** request them via the MRTR
`ListRootsRequest` mechanism (see [SEP-2322][SEP-2322]), which avoids putting
potentially large root lists on every request and follows the "pay as you go"
principle.

A request missing any required field is malformed; the server **MUST** reject it
with `INVALID_PARAMS` (and `400 Bad Request` for HTTP).

#### Response Streaming

These declared capabilities govern what the server may include in the response
stream. [SEP-2322][SEP-2322] (MRTR) defines how server-to-client interactions
are embedded inline within responses via `IncompleteResult`; this SEP specifies
that those interactions are governed by the per-request `clientCapabilities`
declared in `RequestMetaObject`.

For HTTP, any request's response **MAY** be delivered as an SSE stream
(`Content-Type: text/event-stream`) instead of a single JSON object. Only
notifications (e.g., `notifications/progress`, `notifications/message`) flow as
independent messages on this stream, followed by the final result.
Server-to-client interactions (sampling, elicitation, listRoots) are **not**
sent as independent requests — they are embedded as input requests inside an
`IncompleteResult` returned from specific request paths (e.g., `CallTool`,
`GetPrompt`, `ListResources`). The client satisfies the input requests and
retries the original request.

#### Request Cancellation

How a client cancels an in-flight request depends on the transport:

* **HTTP.** Closing the SSE response stream **MUST** be treated by the server
  as cancellation of that request. Because each request has its own response
  stream, the transport-level disconnect is unambiguous.
* **STDIO.** The client **MUST** send a `notifications/cancelled`
  notification referencing the request ID. STDIO has a single shared channel,
  so there is no per-request stream to close.

Servers **SHOULD** stop work on a cancelled request as soon as practical and
**MUST NOT** send any further messages for it.

##### Resumable Streams Are Removed

Because connection drops now implicitly cancel a request, resumable SSE streams
(via `Last-Event-ID` reconnection) are removed. They contradict the
stateless-by-default paradigm: resuming would require the server to retain
per-request state across connection failures.

Workloads that need durability or resumability **MUST** use the tasks
primitive instead, which provides explicit mechanisms for fetching results
after a connection drop.

#### Missing Required Capabilities

A server **MUST NOT** rely on capabilities the client has not declared. If
processing a request requires a capability the client did not declare in its
`clientCapabilities`, the server **MUST** return a JSON-RPC error specifying
the missing capabilities. For HTTP, the response status code MUST be
`400 Bad Request`.

```ts theme={null}
export const MISSING_REQUIRED_CLIENT_CAPABILITY = -32021;

export interface MissingRequiredClientCapabilityError extends Omit<
  JSONRPCErrorResponse,
  "error"
> {
  error: Error & {
    code: typeof MISSING_REQUIRED_CLIENT_CAPABILITY;
    data: {
      /**
       * The capabilities the server requires from the client
       * to process this request.
       */
      requiredCapabilities: ClientCapabilities;
    };
  };
}
```

### `subscriptions/listen` RPC

This SEP introduces a new `subscriptions/listen` RPC that replaces the previous
HTTP GET endpoint and ensures consistent behavior between HTTP and STDIO. A
client uses it to open a long-lived channel for receiving notifications outside
the context of a specific request.

The HTTP GET endpoint used by Streamable HTTP for server-to-client messages is
**removed** in this version of the protocol. All communication uses POST.

Per [SEP-2260][SEP-2260], only notifications (not requests) flow on this
channel; server-initiated requests use MRTR (see Response Streaming above) and
are scoped to a specific client request.

#### Request Schema

```ts theme={null}
export interface SubscriptionsListenRequest extends Request {
  method: "subscriptions/listen";
  params: {
    _meta: {
      "io.modelcontextprotocol/protocolVersion": string;
      "io.modelcontextprotocol/clientInfo": Implementation;
      "io.modelcontextprotocol/clientCapabilities": ClientCapabilities;
      // ... other meta fields
    };

    /**
     * The notifications the client wants to receive on this stream.
     * Each notification type is opt-in; the server **MUST NOT** send
     * notification types the client has not explicitly requested here.
     */
    notifications: {
      /**
       * If true, receive notifications/tools/list_changed.
       */
      toolsListChanged?: boolean;

      /**
       * If true, receive notifications/prompts/list_changed.
       */
      promptsListChanged?: boolean;

      /**
       * If true, receive notifications/resources/list_changed.
       */
      resourcesListChanged?: boolean;

      /**
       * Subscribe to notifications/resources/updated for specific
       * resource URIs. Replaces the resources/subscribe RPC.
       */
      resourceSubscriptions?: string[];
    };
  };
}
```

The `notifications` field is **required** and the client **MUST** explicitly
opt in to each notification type it wants to receive. If a field within
`notifications` is omitted (or set to `false`), the server **MUST NOT** send
notifications of that type.

#### Acknowledgment Notification

The server sends this notification first to acknowledge that the subscription
has been established. The subscription is long-lived and has no natural
"completion result"; it ends when:

* the client explicitly cancels it (closing the SSE stream on HTTP, or sending
  `notifications/cancelled` on STDIO);
* the underlying connection is closed (HTTP timeout, TCP disconnect, STDIO
  process exit); or
* the server tears it down (e.g., shutdown), in which case it **MUST** close
  the SSE stream (HTTP) or send `notifications/cancelled` referencing the
  subscription's request ID (STDIO).

```ts theme={null}
export interface SubscriptionsAcknowledgedNotification extends Notification {
  method: "notifications/subscriptions/acknowledged";
  params: {
    /**
     * The notification subscriptions the server has agreed to honor.
     * Only includes notification types the server actually supports.
     * If the client requested an unsupported notification type
     * (e.g., promptsListChanged when the server has no prompts),
     * it is omitted from this set.
     */
    notifications: {
      toolsListChanged?: boolean;
      promptsListChanged?: boolean;
      resourcesListChanged?: boolean;
      resourceSubscriptions?: string[];
    };
  };
}
```

#### Multiple Concurrent Subscriptions

A client **MAY** have multiple active subscriptions concurrently (e.g., one
listening for tools-list changes, another for resource updates). Each
subscription is identified by the JSON-RPC request ID of its
`SubscriptionsListenRequest`.

To allow STDIO clients to demultiplex notifications belonging to different
subscriptions on the single shared channel, every notification delivered as
part of an active subscription **MUST** include the subscription's request ID
in `_meta`:

```json theme={null}
{
  "jsonrpc": "2.0",
  "method": "notifications/tools/list_changed",
  "params": {
    "_meta": {
      "io.modelcontextprotocol/subscriptionId": "<original listen request id>"
    }
  }
}
```

This same correlation pattern applies to other server-to-client notifications
that need to be associated with a specific request, such as
`notifications/progress` (which uses the originating request's ID).

#### Stopping a Subscription

* **HTTP.** Closing the SSE response stream stops the subscription.
* **STDIO.** The client sends `notifications/cancelled` referencing the listen
  request's ID. The server **MUST** stop sending notifications for that
  subscription.

#### Transport Behavior

**HTTP.** The client sends `SubscriptionsListenRequest` via `POST`. The server's
response is an open SSE stream (`Content-Type: text/event-stream`), and the
first JSON-RPC message on this stream **MUST** be a
`SubscriptionsAcknowledgedNotification`.

**STDIO.** The client sends `SubscriptionsListenRequest` at any time. The server
**MUST** acknowledge it by sending a `SubscriptionsAcknowledgedNotification`.
Subsequent notifications flow on the bidirectional STDIO channel, each tagged
with the subscription's request ID as described above. If the connection is
terminated (e.g., the server crashes and restarts), the client **MUST** re-send
`SubscriptionsListenRequest` to re-establish its subscriptions.

### Deprecated and Removed RPCs

To simplify the protocol and align with the move to per-request capabilities,
the following RPC methods and notifications are removed:

* `initialize` / `notifications/initialized`: The initialization handshake is
  removed. Version negotiation is handled per-request via `MCP-Protocol-Version`
  headers and `_meta` fields. Capability discovery is handled by
  `server/discover`.
* `logging/setLevel`: Removed. The log level is now specified per-request via
  the `'io.modelcontextprotocol/logLevel'` `_meta` field. There is no
  replacement RPC.
* `roots/list`: Removed as a top-level server-to-client RPC. Servers that need
  the client's roots **MUST** request them via the MRTR `ListRootsRequest`
  mechanism (see SEP-2322).
* `notifications/roots/list_changed`: Removed. Roots are fetched on demand via
  MRTR, so there is no need for a change notification.
* `resources/subscribe` / `resources/unsubscribe`: These methods are removed.
  Resource subscriptions are inherently stateful — the server must remember
  which resources each client has subscribed to. Instead, clients declare the
  resources they want updates for in the `notifications` param of the
  `subscriptions/listen` request. The server sends
  `notifications/resources/updated` on the listen stream for matching resources.
* `ping`: Removed in **both directions**. Server-to-client ping is removed
  because servers can no longer independently send requests. Client-to-server
  ping is also removed because any normal RPC call already proves server
  liveness, and transport-layer mechanisms (HTTP keep-alives, SSE comments,
  STDIO process status) handle connection-health checks more appropriately.

## Rationale

### Stateless-First by Default

The primary design decision of this SEP is to remove the mandatory
initialization handshake, making stateless interaction the default model for the
protocol. This choice is rooted in the "pay as you go" principle and the desire
to align MCP with modern, cloud-native architecture. By making the simplest
interaction model the default, we lower the barrier to entry and reduce
implementation complexity for the most common use cases. This immediately
enables straightforward horizontal scaling and improves resilience, as any
request can be handled by any server instance.

#### Alternative Considered: Optional Handshake

An alternative we considered was to keep the existing stateful handshake but
make it optional. In this model, a client could choose to either perform the
handshake to establish a persistent session or skip it and send self-contained
requests.

#### Why it was rejected:

Supporting two parallel interaction models would have dramatically increased the
complexity of the protocol and every implementation. Servers and clients would
need to build, test, and maintain two separate logic paths, leading to a larger
surface area for bugs. It also violates the design principle of having one
clear, obvious way to perform a core function. By making a clean break, we
ensure the entire ecosystem can move forward and benefit from a simpler, more
scalable, and more robust foundation.

### Explicit Session Management

This proposal originally included dedicated `sessions/create` and
`sessions/delete` RPCs to manage the lifecycle of a logical session.

Session management is now addressed separately by [SEP-2567][SEP-2567], which
proposes removing sessions entirely and replacing them with explicit state
handles. This aligns with the [sessions-vs-sessionless
decision][sessions-decision] made by the Core Maintainers.

### Separation of Concerns

A core principle of this proposal is the "unbundling" of the monolithic
initialization handshake into a suite of discrete, single-purpose RPCs. The
original handshake mixed the concerns of protocol negotiation and capability
discovery into a single, complex interaction. The new design explicitly
separates these:

* **Discovery**: Handled exclusively by `server/discover`.
* **Capabilities**: Handled on a per-request basis via the `_meta` field or the
  `subscriptions/listen` RPC.

The rationale for this is to create a more modular, flexible, and understandable
protocol. Each component now has a single, well-defined responsibility. This
allows clients to use only the parts of the protocol they need, adhering to our
"pay as you go" principle.

#### Alternative Considered: A Monolithic Handshake

We could have kept a single, monolithic handshake RPC and simply added more
parameters and complex logic to it to support the stateless-first model.

#### Why it was rejected:

A single, do-it-all RPC is difficult to implement, test, and evolve. It forces
all clients, even the simplest ones, to be aware of the protocol's most complex
features. By separating these concerns, we've made the protocol easier to learn
and implement correctly, while also making it more flexible and extensible for
the future.

## Backward Compatibility

While this proposal attempts to preserve existing functionality and use-cases,
this proposal introduces a **fundamental, backward-incompatible change**. Thus,
it will require a new version of the protocol.

### Supporting Multiple Versions

While this SEP removes the `initialize` handshake, a server that wishes to
support both old and new clients **MAY** do so. Such a server can continue to
implement the old `initialize` RPC to handle legacy clients, while also exposing
the new stateless RPCs (`server/discover`, etc.) for updated clients.

Both servers and clients should be able to handle changes in the versions
appropriately. Two example scenarios are outlined below, where vPrev indicates
the version prior to the SEP, and vAfter indicates a version after it.

#### Client (supporting vPrev) → Server (vPrev, vPost)

1. Client sends initialization
2. Server supports vPrev, so initialization is returned per spec
3. Client and server communicate per `vPrev`.

#### Client (supporting vPrev, vPost) → Server (vPrev)

For HTTP, the client may attempt any vPost request (e.g., `tools/list` with the
MCP Protocol Version header). The server returns `400 Bad Request` (or
`Unsupported protocol version`); the client falls back to vPrev (and performs
initialization) for future requests.

For STDIO, the client cannot rely on a per-request error to detect the server's
version. A client that supports both a vPost (which does not require
initialization) **and** a legacy version that does require `initialize`
**SHOULD** probe with `server/discover` first to determine which to use:

1. Client sends `server/discover` with the MCP Protocol Version `_meta` field
   set to its preferred vPost.
2. If the server supports vPost (or any vPost-style version the client also
   supports), the client uses the discovered version for subsequent requests.
3. If the server returns `Unsupported protocol version` or `Method not found`,
   the client falls back to its supported legacy version and performs the
   `initialize` handshake.

A client that supports only vPost-style versions has no need to probe — it
simply uses its preferred version and handles `Unsupported protocol version`
errors normally.

## Security Implications

Without a session handshake, every request must be independently authenticated
and authorized. Implementations **MUST** ensure that authentication is not
bypassed by the removal of the initialization phase.

Beyond per-request authentication, this proposal does not introduce additional
security concerns.

## Reference Implementation

// TODO

## FAQ

### What is protocol level statelessness?

[Wikipedia](https://en.wikipedia.org/wiki/Stateless_protocol) defines a
stateless protocol as:

> A stateless protocol is a communication protocol in which the receiver must
> not retain session state from previous requests. The sender transfers relevant
> session state to the receiver in such a way that every request can be
> understood in isolation, that is without reference to session state from
> previous requests retained by the receiver.

This does NOT mean that you can't build stateful applications on top of a
stateless protocol. HTTP is an example of a stateless protocol, which most of
the web is built on today. However it does mean that the state cannot exist *in
the protocol itself*, and should instead specify the state in the request (or
failing that, a reference to the state for the server or client to track).

### Does this make MCP a fully stateless protocol?

Not entirely (hence 'by default'). Depending on your interpretation of
"requests", the SSE streams mentioned (both client-initiated and
server-initiated) tend to have multiple requests within a context of a stream.
However, these streams are constrained to a single HTTP request and optional to
use, meaning that the complexity is both constrained and optional to use when
the situation requires it.

### Why is it important for STDIO to be stateless as well?

The transport MCP is using should be an implementation detail only. If one
version of a protocol supports functionality that doesn't cleanly map over to
another version of the protocol, they are really two different protocols.

This makes it easy for developers to switch their services from one transport to
another without needing to make significant changes to the behavior of their
applications, and easier to proxy between different transports correctly.
Otherwise, there will continue to be feature gaps and division between these
different implementations, leading to both confusion and incompatibility.

### How does `server/discover` relate to the MCP Server Card?

The `server/discover` RPC overlaps with the [MCP Server Card][SEP-2127]
proposal, which defines a `.well-known/mcp.json` document for HTTP-based
discovery. Both mechanisms are intentionally retained: the Server Card is
well-suited to HTTP (no auth required, cacheable, indexable) while
`server/discover` provides a unified RPC interface that works consistently
across HTTP and STDIO transports. The two should be aligned on content where
applicable.

## Open Questions

### What belongs in `_meta` vs. as a top-level protocol field?

This SEP places several previously-handshake-negotiated values
(`protocolVersion`, `clientInfo`, `roots`, `logLevel`, `clientCapabilities`)
into per-request `_meta` fields under the `io.modelcontextprotocol/` namespace.
This follows the spec's allowance for "purpose-specific metadata" reserved by
definitions in the schema.

However, this risks overloading `_meta` over time — at what point do we add
top-level fields again? One possible distinction: required protocol-level fields
(e.g., `protocolVersion`) might better live as top-level fields, while optional
or extension-provided values stay in `_meta`. This question deserves broader
discussion before this SEP is finalized.

### Should `clientInfo` be part of `ClientCapabilities`?

Currently, `clientInfo` (`Implementation` type) and `clientCapabilities`
(`ClientCapabilities` type) are separate fields. In a per-request model, having
a single field for all client metadata would reduce overhead. However,
`clientInfo` serves a different purpose (identity/UI) than capabilities (feature
negotiation). Should `clientInfo` be folded into `ClientCapabilities`, remain a
separate per-request `_meta` field, or be handled through a different mechanism
entirely (e.g., only sent via `subscriptions/listen`)?

## Changes since SEP became Final

This SEP is preserved as a historical record of what was accepted. The list
below tracks changes made to the specification after this SEP reached Final
status. Refer to the current
[specification](https://modelcontextprotocol.io/specification) for the
authoritative, up-to-date requirements.

* **Client identity became optional request metadata.**
  [#3002](https://github.com/modelcontextprotocol/modelcontextprotocol/pull/3002)
  made `io.modelcontextprotocol/clientInfo` optional. Clients **SHOULD** include
  it on every request unless specifically configured not to do so.
* **Server identity moved to optional result metadata.**
  [#3002](https://github.com/modelcontextprotocol/modelcontextprotocol/pull/3002)
  introduced `io.modelcontextprotocol/serverInfo` in result `_meta` and removed
  the top-level `DiscoverResult.serverInfo` field to avoid duplicate
  representations. Servers **SHOULD** include this metadata on every result
  unless specifically configured not to do so.
* **Subscriptions gained a graceful completion result.**
  [#2953](https://github.com/modelcontextprotocol/modelcontextprotocol/pull/2953)
  defined a `subscriptions/listen` result for server-initiated graceful
  closure, replacing the SEP's statement that a subscription has no natural
  completion result. Servers **SHOULD** send this result before closing the
  stream.

[SEP-2127]: https://github.com/modelcontextprotocol/modelcontextprotocol/pull/2127

[SEP-2243]: https://github.com/modelcontextprotocol/modelcontextprotocol/pull/2243

[SEP-2260]: https://github.com/modelcontextprotocol/modelcontextprotocol/pull/2260

[SEP-2322]: https://github.com/modelcontextprotocol/modelcontextprotocol/pull/2322

[SEP-2567]: https://github.com/modelcontextprotocol/modelcontextprotocol/pull/2567

[sessions-decision]: https://github.com/modelcontextprotocol/transports-wg/blob/main/proposals/stateless/session-removal-decision.md