# SEP-2577: Deprecate Roots, Sampling, and Logging
Source: https://modelcontextprotocol.io/seps/2577-deprecate-roots-sampling-and-logging

Deprecate Roots, Sampling, and Logging

Final

Standards Track

> [!NOTE]
>
> This SEP has reached Final status and is preserved as a historical record of
> the design as accepted. Changes made to the protocol after finalization are
> not reflected here. Refer to the [current
> specification](/specification/latest) and its changelog for authoritative
> requirements.

| Field | Value |
| - | - |
| **SEP** | 2577 |
| **Title** | Deprecate Roots, Sampling, and Logging |
| **Status** | Final |
| **Type** | Standards Track |
| **Created** | 2026-04-14 |
| **Author(s)** | Kurtis Van Gent ([@kurtisvg](https://github.com/kurtisvg)) |
| **Sponsor** | [@kurtisvg](https://github.com/kurtisvg) |
| **PR** | [#2577](https://github.com/modelcontextprotocol/modelcontextprotocol/pull/2577) |

***

## Abstract

This SEP deprecates the following core protocol features:

* **Roots** (`roots/list`, `notifications/roots/list_changed`)
* **Sampling** (`sampling/createMessage`,
  `ClientCapabilities.tasks.requests.sampling`)
* **Logging** (`logging/setLevel`, `notifications/message`)

These features are deprecated starting in the specification version that
includes this SEP (expected June 2026). They will continue to be fully
functional in all specification versions released within one year of that
version's release.

Each of those subsequent versions will in turn support the features for one year
after its own release, assuming the one-year-per-version support policy proposed
in a separate SEP. This provides implementations with an extended migration
window before the features are fully removed.

During the deprecation period, wire-level behavior is unchanged. No types are
removed, no capability negotiation changes, and no existing implementations
break. The deprecation serves as a signal to the ecosystem to stop building on
these features and to plan for their eventual removal.

## Motivation

The MCP specification aims to remain minimal and focused. Features that see low
adoption, overlap with existing alternatives, or impose disproportionate
implementation burden relative to their value are candidates for removal.
Keeping such features in the core specification increases the burden for every
client and server, slows protocol evolution, and makes the specification harder
to learn. The following three features meet these criteria.

Deprecating these features was proposed during a recent core contributor
meeting. This SEP formalizes that proposal with a concrete implementation plan.
See [discussion #2536][discussion-2536].

### Roots

Roots provides "informational guidance" about which directories or files a
server should operate on. In practice:

* **Low adoption**: Few clients implement roots support, and few servers rely on
  it. The [feature support matrix][feature-matrix] shows limited client
  coverage.
* **Vague semantics**: The specification describes roots as informational —
  servers are not required to respect them, which reduces their utility.
* **Overlapping alternatives**: Working directory context can be provided
  through tool parameters, resource URIs, server configuration, or environment
  variables — all of which are more explicit.

### Sampling

Sampling allows servers to request LLM completions from the client. While
conceptually powerful, it has struggled with adoption:

* **Complex to implement**: Correct sampling implementation requires
  human-in-the-loop approval, model selection logic, security considerations,
  and (since SEP-1577) tool loop support. This complexity has contributed to low
  client adoption.
* **Low adoption**: The [feature support matrix][feature-matrix] shows that few
  clients support sampling, despite the feature being available since the
  November 2024 specification.
* **Direct alternatives**: Servers that need LLM capabilities can integrate
  directly with LLM provider APIs, giving them full control over model
  selection, parameters, and streaming.

### Logging

Logging allows servers to send structured log messages to clients via the
protocol:

* **Overlapping infrastructure**: Standard logging mechanisms (stderr for stdio
  transports, OpenTelemetry for structured observability) are mature, widely
  adopted, and better suited to logging than an application-protocol channel.
* **Low value relative to complexity**: Adding log message types, severity
  levels, and the `logging/setLevel` request to the core specification increases
  the implementation surface for all clients and servers.

[discussion-2536]: https://github.com/modelcontextprotocol/modelcontextprotocol/discussions/2536

[feature-matrix]: https://modelcontextprotocol.io/clients#feature-support-matrix

## Specification

### Overview of changes

1. Mark deprecated features with `@deprecated` annotations in the schema
2. Add deprecation notices to feature documentation pages
3. No wire-level protocol changes during the deprecation period

### Schema changes

Add `@deprecated` JSDoc annotations to the following items in
`schema/draft/schema.ts`. No types, interfaces, or union members are removed.

#### Deprecated capabilities

| Capability | Location |
| - | - |
| `ClientCapabilities.roots` | Client capability for listing roots |
| `ClientCapabilities.sampling` | Client capability for LLM sampling |
| `ClientCapabilities.tasks.requests.sampling` | Task-augmented sampling sub-capability |
| `ServerCapabilities.logging` | Server capability for log messages |

#### Deprecated types — Roots

| Type | Description |
| - | - |
| `Root` | Represents a root directory or file |
| `ListRootsRequest` | Server-to-client request for `roots/list` |
| `ListRootsResult` | Result containing roots array |
| `ListRootsResultResponse` | JSON-RPC response wrapper |
| `RootsListChangedNotification` | Client notification when roots change |

#### Deprecated types — Sampling

| Type | Description |
| - | - |
| `CreateMessageRequestParams` | Parameters for `sampling/createMessage` |
| `CreateMessageRequest` | Server-to-client request for sampling |
| `CreateMessageResult` | Result from a sampling request |
| `CreateMessageResultResponse` | JSON-RPC response wrapper |
| `SamplingMessage` | A message in a sampling conversation |
| `SamplingMessageContentBlock` | Content block union for sampling messages |
| `ToolChoice` | Controls model tool selection during sampling |
| `ToolUseContent` | Tool use content block in sampling messages |
| `ToolResultContent` | Tool result content block in sampling messages |
| `ModelPreferences` | Server preferences for model selection |
| `ModelHint` | Hints for model selection |

#### Deprecated types — Logging

| Type | Description |
| - | - |
| `LoggingLevel` | Syslog severity level enum |
| `SetLevelRequestParams` | Parameters for `logging/setLevel` |
| `SetLevelRequest` | Client-to-server request to set level |
| `SetLevelResultResponse` | JSON-RPC response wrapper |
| `LoggingMessageNotificationParams` | Parameters for log message notification |
| `LoggingMessageNotification` | Server-to-client log message |

#### Annotation format

Each deprecated item SHOULD receive a JSDoc `@deprecated` tag with a brief
explanation:

```typescript theme={null}
/**
 * Present if the client supports listing roots.
 *
 * @deprecated Deprecated as of this specification version. Will be included
 * in all versions released within one year, then may be removed.
 */
roots?: {
  listChanged?: boolean;
};
```

#### Union types

The following union types reference deprecated types but MUST NOT be modified
during the deprecation period. They will be updated when the deprecated types
are removed:

* `ClientNotification` (includes `RootsListChangedNotification`)
* `ClientResult` (includes `CreateMessageResult`, `ListRootsResult`)
* `ServerRequest` (includes `CreateMessageRequest`, `ListRootsRequest`)
* `ServerNotification` (includes `LoggingMessageNotification`)

### Documentation changes

Add a deprecation warning block at the top of each feature's documentation page,
after the title:

**`docs/specification/draft/client/roots.mdx`:**

```mdx theme={null}
<Warning>
**Deprecated**: The Roots feature is deprecated as of this specification
version. It will remain fully functional in all specification versions released
within one year of the <YYYY-MM-DD> release. Each of those versions will
continue to support it for one year after its own release.
</Warning>
```

**`docs/specification/draft/client/sampling.mdx`:**

```mdx theme={null}
<Warning>
**Deprecated**: The Sampling feature is deprecated as of this specification
version. It will remain fully functional in all specification versions released
within one year of the <YYYY-MM-DD> release. Each of those versions will
continue to support it for one year after its own release.
</Warning>
```

**`docs/specification/draft/server/utilities/logging.mdx`:**

```mdx theme={null}
<Warning>
**Deprecated**: The Logging feature is deprecated as of this specification
version. It will remain fully functional in all specification versions released
within one year of the <YYYY-MM-DD> release. Each of those versions will
continue to support it for one year after its own release.
</Warning>
```

### Capability negotiation

During the deprecation period, capability negotiation is **unchanged**:

* Clients and servers that support deprecated features SHOULD continue to
  declare the corresponding capabilities.
* Implementations that encounter deprecated capabilities MUST still handle them
  correctly.
* Implementations SHOULD emit a warning (e.g., in logs or developer tooling)
  when deprecated capabilities are negotiated.
* New implementations SHOULD NOT add support for deprecated features unless
  needed for backward compatibility with existing counterparts.

### Timeline

* **Deprecated**: In the next specification release (currently planned for June
  2026\).
* **Included in subsequent releases**: All specification versions released
  within one year of this version's release MUST continue to include these
  features as deprecated.
* **Per-version support**: Each version that includes these features will
  support them for one year after that version's release, per the
  one-year-per-version support policy proposed in a separate SEP.
* **Removal**: Specification versions released more than one year after this
  version's release MAY remove these features entirely.

## Rationale

### Why deprecate rather than move to extensions?

These features are already implemented in many clients and servers. The
extensions mechanism (SEP-2133) specifies that unless an extension is provided,
implementations must behave as if the extension is not present. Retrofitting
this logic into existing SDKs — especially across multiple protocol versions —
would be complex and error-prone. Deprecation followed by removal is less
disruptive: implementations can continue using the features as-is during the
transition period, then simply stop when the features are removed.

### Why deprecate rather than remove immediately?

While adoption of these features is low, they are still in use. Removing them
immediately would cause unnecessary churn and disruption for users, client and
server owners, and SDK builders. A deprecation window minimizes this impact by
giving the ecosystem time to migrate at its own pace.

### Why these three features specifically?

These were identified during a core contributor meeting as the features with the
weakest adoption-to-complexity ratio. Each has viable alternatives outside the
protocol, and none are critical to the core resource/tool/prompt interaction
model that defines MCP. See [discussion #2536][discussion-2536].

## Backward Compatibility

During the deprecation period, there are **no backward compatibility issues**.
All deprecated features continue to work identically. No wire-level changes are
introduced.

After removal (in specification versions released more than one year after this
version):

* Implementations negotiating an older protocol version that includes these
  features will still have access to them through that version's schema.
* Implementations negotiating a version that has removed these features will no
  longer have access to them.

## Security Implications

Deprecating these features has a **net positive** effect on security:

* **Sampling** is the most security-sensitive of the three. It allows servers to
  request LLM completions through the client, which creates attack surface for
  prompt injection and data exfiltration. Removing it reduces this risk.
* **Roots** exposes information about the client's filesystem to servers.
  Removing it reduces the risk of servers using root information to attempt
  directory traversal or access files outside intended boundaries.
* **Logging** has minimal security implications, but removing it simplifies the
  protocol surface area.

No new security concerns are introduced by deprecation.

## Reference Implementation

No reference implementation is required. This SEP only marks existing
functionality as deprecated — no new protocol behavior is introduced.