# SEP-2596: Specification Feature Lifecycle and Deprecation Policy
Source: https://modelcontextprotocol.io/seps/2596-spec-feature-lifecycle-and-deprecation

Specification Feature Lifecycle and Deprecation Policy

Final

Process

> [!NOTE]
>
> This SEP has reached Final status and is preserved as a historical record of
> the design as accepted. Changes made to the protocol after finalization are
> not reflected here. Refer to the [current
> specification](/specification/latest) and its changelog for authoritative
> requirements.

| Field | Value |
| - | - |
| **SEP** | 2596 |
| **Title** | Specification Feature Lifecycle and Deprecation Policy |
| **Status** | Final |
| **Type** | Process |
| **Created** | 2026-04-17 |
| **Author(s)** | Den Delimarsky ([@localden](https://github.com/localden)) |
| **Sponsor** | [@localden](https://github.com/localden) |
| **PR** | [#2596](https://github.com/modelcontextprotocol/modelcontextprotocol/pull/2596) |

***

## Abstract

This SEP defines a lifecycle for individual features within the Model Context Protocol
specification, separate from the revision lifecycle of the specification document itself. It
introduces three feature states (Active, Deprecated, Removed), the criteria and procedure for
moving between them, a minimum window between deprecation and removal, and the documentation
required at each transition. The goal is a predictable timeline that SDK authors and implementers
can plan migrations against when protocol surface area is retired.

## Motivation

The specification has already retired or signaled retirement of several features, but each case
has been handled ad hoc:

* The HTTP+SSE transport is described as "deprecated" in the
  [Streamable HTTP backwards-compatibility guidance][transports-compat], with no stated removal
  date.
* The `includeContext` values `"thisServer"` and `"allServers"` are labeled "soft-deprecated" in
  [`sampling/createMessage`][sampling-includecontext] and in `schema.ts`, with the note that they
  "may be removed in future spec releases."
* JSON-RPC batching was added in revision `2025-03-26` and removed in `2025-06-18`, a single
  release later, with no deprecation period.
* Open proposals such as consolidating `Resource` and `ResourceTemplate` ([#1540][issue-1540]) and
  deprecating roots, sampling, and logging ([SEP-2577][sep-2577]) would each retire existing
  surface area but have no process to follow.

This inconsistency has costs. Implementers cannot tell whether "deprecated" and "soft-deprecated"
mean different things, or how long either state lasts before removal. Community questions such as
[discussion #2177][disc-2177] (asking when the SSE transport will actually be removed) have no
policy to point to. At the [NYC maintainer meeting][nyc-2026-03-31], large implementers described
indefinite support for past protocol versions as "corrosive tech debt." The [Stability over
velocity][design-principles] design principle observes that "removing from \[the spec] is nearly
impossible" but offers no path for the cases where removal is warranted.

The Core Maintainers agreed at the [April 1, 2026 meeting][cm-2026-04-01] that MCP needs "a formal
versioning status and a defined deprecation cycle" with "direction agreed, mechanics TBD." This SEP
proposes those mechanics.

## Specification

### Scope

This policy governs **features** of the MCP core specification: protocol messages, capabilities,
transports, schema types, and normative behavioral requirements. It does not govern the
independent lifecycle of SDK-specific APIs, registry policies, or the revision lifecycle of the
specification document itself (Draft, Current, Final), which is defined in the [versioning
guide][versioning].

Note that "Final" is used in two senses in this document: a specification *revision* is Final when
superseded by a later one (per the versioning guide), and a *SEP* reaches Final when its status
advances per the [SEP guidelines][sep-guidelines]. Context disambiguates; where it does not, this
document writes "the SEP reaches Final" or "Final revision" explicitly.

### Feature states

A specification feature is in exactly one of three states:

| State | Meaning | Implementer expectation |
| - | - | - |
| **Active** | The feature is part of the Current specification revision with no planned removal. | Implement per the feature's normative requirements. |
| **Deprecated** | The feature remains in the specification but is scheduled for removal. A migration path is documented (see below). | New implementations SHOULD NOT adopt the feature. Existing implementations SHOULD migrate before the earliest removal date. |
| **Removed** | The feature has been deleted from `draft` and will be absent from the next Current revision. It remains documented in the Final revision it last appeared in. | Implementations targeting that next Current revision MUST NOT depend on the feature. |

The term "soft-deprecated" is retired. Existing uses in the specification are reclassified as
Deprecated under this policy (see [Transition](#transition)).

Removal from the specification does not oblige an SDK to drop the feature from releases that
continue to support an earlier revision in which it was Active or Deprecated; that timeline is
governed by the SDK's own revision-support policy (see [Open Questions](#open-questions)).

A Deprecated feature MAY be restored to Active by a SEP that supersedes the deprecation SEP and
documents the changed circumstances. Restoration follows the same approval path as deprecation. If
the feature is later deprecated again, the minimum deprecation window in [Deprecating a
feature](#deprecating-a-feature) is measured afresh from the revision in which the new deprecation
takes effect.

### Deprecating a feature

A feature MAY be proposed for deprecation when at least one of the following holds:

* It has been superseded by another feature that covers the same use cases.
* It presents a security, privacy, or interoperability risk that cannot be mitigated in place.
* Ecosystem telemetry or SDK maintainer consensus indicates negligible adoption relative to its
  maintenance cost.

Deprecation is a specification change and therefore requires a SEP per the [SEP
guidelines][sep-guidelines]. The deprecation SEP MUST:

1. Identify the feature by name and link to its definition in `schema.ts` (where applicable) and
   the specification prose.
2. State the rationale against the criteria above.
3. Document the migration path, or state explicitly that none is required. If the migration path
   names a replacement feature, that feature MUST be Active in the revision in which the
   deprecation takes effect; the replacement and the deprecation MAY land in the same revision. A
   feature is not deprecated under this policy while its documented replacement is still only in
   `draft`.
4. Specify the **minimum deprecation window**: the number of months, at least twelve, that the
   feature MUST remain Deprecated before it is eligible for removal. The window is measured from
   the release of the specification revision in which the feature is first marked Deprecated, not
   from the date the SEP reaches Final. The feature becomes eligible for removal in the first
   specification revision released as Current on or after the window elapses; that point is the
   feature's **earliest removal**.

When the deprecation SEP reaches Final the deprecation is scheduled: the following changes land in
the draft specification (`schema/draft/` and `docs/specification/draft/`). The feature becomes
Deprecated when the revision carrying these changes is released as Current under the [versioning
guide][versioning], and the minimum deprecation window is counted from that release. Anchoring the
clock to the revision release means every feature deprecated in the same revision shares one
earliest removal rather than each carrying a date derived from when its own SEP happened to land.

* The feature's entry in `schema.ts` gains a `@deprecated` JSDoc tag referencing the deprecation
  SEP and the revision in which the deprecation takes effect.
* The specification prose for the feature gains a deprecation notice with the same information.
* The `changelog.mdx` for that revision gains an entry under a "Deprecated" heading. This SEP
  introduces "Deprecated" and "Removed" as standing changelog headings alongside the existing
  Major/Minor/Other groupings.
* The feature is added to the [deprecated registry](#the-deprecated-registry) with its deprecation
  SEP, the revision in which it became Deprecated, its migration path, and its earliest removal.

### The deprecated registry

`docs/specification/draft/deprecated.mdx` is a single page listing every feature currently in the
Deprecated state. It is the canonical answer to "what is on its way out, and by when," so that an
implementer does not have to reconstruct that picture from deprecation entries spread across
revision changelogs. Each row records the feature, its deprecation SEP, the revision in which it
became Deprecated, the documented migration path, and its earliest removal. A deprecation adds a
row; a removal moves the row to a Removed section of the same page with a link to the changelog
entry, so the page also serves as the historical record. The registry carries no normative force
of its own; it is a derived view kept consistent with the per-feature notices and changelog
entries, which are the normative records.

### Tier 1 SDK obligations

A feature lifecycle is only as effective as the implementations that surface it to consumers. The
specification artifacts above record that a feature is Deprecated; Tier 1 SDKs (per
[SEP-1730][sep-1730]) deliver that record to the implementers who would otherwise discover the
removal by breakage. Once the revision in which a feature becomes Deprecated is released as
Current, Tier 1 SDKs:

* MUST mark the corresponding API surface deprecated using the language's native mechanism (for
  example `@Deprecated` in Java, `[Obsolete]` in .NET, `@deprecated` JSDoc in TypeScript, the
  `Deprecated:` doc convention in Go) in their next release, referencing the deprecation SEP and
  the earliest removal date where the mechanism permits. The marker applies to the SDK API surface
  and is not conditioned on the specification revision a consumer targets; surfacing it to
  consumers still on an earlier revision is intentional forward signal.
* SHOULD emit a runtime warning when a deprecated feature is exercised, using the language's
  idiomatic mechanism (for example Python's `DeprecationWarning`, Node.js's
  `process.emitWarning`, or a configurable logger). A runtime warning reaches developers who never
  read API documentation and is an observable signal a conformance test can assert against.

These obligations are conformance criteria for Tier 1 status. A Tier 1 SDK that persistently fails
to surface a Deprecated feature is subject to the [Tier Relegation Process][sep-1730-relegation]
in [SEP-1730][sep-1730].

### Removing a feature

1. Once a feature is set for removal, the removal is executed at the discretion of the Core
   Maintainers after the minimum deprecation window has elapsed, during release preparation,
   under the [governance decision process][governance-decisions]. Removal does not require its
   own SEP. Before removing a feature the Core Maintainers MUST confirm that the migration target
   named in the deprecation SEP, if any, is still Active.
2. A SEP is required for any other change to a deprecation or removal, for example extending or
   shortening the timeline ([Expedited removal](#expedited-removal)) or restoring the feature to
   Active ([Feature states](#feature-states)).

Note that features may remain Deprecated, without removal, for much longer than the minimum
deprecation window.

SDKs implement deprecation as part of the [SDK Tiering System][sep-1730] (see [Tier 1 SDK
obligations](#tier-1-sdk-obligations)); removal imposes no additional requirements on SDK
maintainers.

When a removal decision is taken, the feature is deleted from `schema/draft/schema.ts` (where
present) and the draft specification prose; `changelog.mdx` for that revision gains an entry under
the "Removed" heading that links to the deprecation SEP and the last Final revision in which the
feature was present; and the feature's [registry](#the-deprecated-registry) row moves to the
Removed section with a link to that changelog entry.

### Expedited removal

The twelve-month floor MAY be shortened when the feature presents an active security risk, meaning
a vulnerability with a published security advisory or documented in-the-wild exploitation for which
no in-place mitigation exists. Shortening the window requires Core Maintainer approval under the
[governance decision process][governance-decisions], recorded in the deprecation SEP or, where the
risk surfaces after that SEP is already Final, in a short expedited-removal SEP that references it.
The shortened window MUST still provide at least ninety days between the feature becoming
Deprecated and its earliest removal.

### Roles

| Action | Who |
| - | - |
| Propose deprecation, extension, or restoration | Any contributor, per the SEP process |
| Sponsor | A Maintainer or Core Maintainer, per the SEP process |
| Approve a deprecation SEP | Core Maintainers, per the [governance decision process][governance-decisions] |
| Decide a removal during release preparation | Core Maintainers, per the [governance decision process][governance-decisions] |
| Approve an extension or restoration SEP | Core Maintainers, per the [governance decision process][governance-decisions] |
| Approve expedited removal | Core Maintainers, per the [governance decision process][governance-decisions] |

As with all Core Maintainer decisions, Lead Maintainers retain veto authority over each of the
approvals above, per the [governance roles][governance-roles] definition.

[governance-roles]: https://modelcontextprotocol.io/community/governance#roles

### Transition

Two features were already described as deprecated in the specification before this policy existed
(see [Motivation](#motivation)). When this SEP reaches Final they are classified as Deprecated and
seeded into the [registry](#the-deprecated-registry); the deprecation-SEP requirements in
[Deprecating a feature](#deprecating-a-feature) are not applied retroactively. The deprecation
decision in each case predates this policy; this section records it under the new vocabulary so the
terms "deprecated" and "soft-deprecated" carry a single defined meaning going forward.

Both features were publicly deprecated well over twelve months before this SEP, so the minimum
deprecation window has in practice already been served; re-anchoring their clock to a future
revision release would restart a window the ecosystem has already had. Each is therefore given a
three-month grace period from the date this SEP reaches Final before it is eligible for removal,
matching the floor the [Expedited removal](#expedited-removal) clause sets for the shortest
permissible window. Removal still follows [Removing a feature](#removing-a-feature): a Core
Maintainer decision at release preparation, not an automatic event when the grace period ends.

| Feature | Migration target | Earliest removal |
| - | - | - |
| HTTP+SSE transport | [Streamable HTTP][transports-compat] | Three months after this SEP is Final |
| `includeContext: "thisServer"` / `"allServers"` | Omit the field or use `"none"` | Follows Sampling ([SEP-2577][sep-2577]) |

`includeContext` is a parameter of `sampling/createMessage`. [SEP-2577][sep-2577] deprecates the
Sampling feature as a whole; the two affected `includeContext` values follow that feature's
deprecation schedule rather than carrying an independent removal clock, and are removed no later
than Sampling itself.

This grandfathering applies only to features the specification already described as deprecated on
the date this SEP reaches Final. Every subsequent deprecation follows [Deprecating a
feature](#deprecating-a-feature) in full, and removal of the grandfathered features follows
[Removing a feature](#removing-a-feature) without exception.

When this SEP reaches Final the following land in `draft/` directly, with no separate
implementation gate: the [versioning guide][versioning] is updated to reference this policy;
`deprecated.mdx` is created seeded with the two features above; the "Deprecated" heading is added
to `changelog.mdx` with both entries; and each feature gains the `@deprecated` schema annotation
and prose notice described in [Deprecating a feature](#deprecating-a-feature). For
`includeContext` the annotation is on the property as a whole, since per-value `@deprecated` tags
are not expressible on a string-literal union; the HTTP+SSE transport has no `schema.ts` types and
is annotated in the transport prose only.

## Rationale

### Why a separate state model from specification revisions?

The [versioning guide][versioning] already defines Draft, Current, and Final for specification
*revisions*. Those states describe the editorial maturity of a whole document and say nothing about
whether a given message or field within a Current revision is on its way out. The [Kubernetes
deprecation policy][k8s-deprecation], the [Node.js deprecation cycle][nodejs-deprecation], and IETF
practice such as [RFC 8996][rfc-8996] (which deprecates TLS 1.0 and 1.1 within the TLS protocol
family) all maintain feature-level deprecation rules alongside their release versioning for this
reason.

### Why a SEP to deprecate but not to remove?

The deliberation that needs community review is the decision to retire a feature and the choice of
migration path; that is what the deprecation SEP carries. Once it reaches Final the project has
committed to removal and fixed the earliest date, so carrying out that decision on schedule adds no
new judgment and a second SEP for it is process for its own sake. The deliberate maintainer
decision still exists as the release-preparation removal decision and its confirmations in
[Removing a feature](#removing-a-feature), mirroring the tier advancement procedure in
[SEP-1730][sep-1730] where advancement is a maintainer decision rather than a timer expiring. A SEP
is reserved for the cases that do change the committed outcome: extending the window, restoring the
feature, or shortening the floor for a security risk. This keeps the process consistent with the
[SEP guidelines][sep-guidelines] treating a change to protocol surface area as SEP-worthy while not
demanding a SEP to ratify a change already made.

### Why twelve months?

The [NYC maintainer meeting][nyc-2026-03-31] floated a "one year supported plus one year
deprecation" model and recorded reluctance to commit to longer windows given how quickly the
agentic space is moving. The same discussion flagged even that model as a possible burden on SDK
maintainers; this SEP keeps the twelve-month floor because removal is permissive rather than
automatic ([Removing a feature](#removing-a-feature)), so a feature stays Deprecated as long as the
ecosystem needs rather than the SDKs racing the calendar. Measuring the window from the
revision release rather than from the SEP date keeps it observable: it is the same clock SDK
authors and implementers already track for the revision itself. Because the deprecation only takes
effect when its revision is released, a replacement introduced in that same revision is proven over
the twelve-month window itself; a separate prior revision is not required for that purpose. The
window spans at least two of
the six-month release cycles discussed at the same meeting: one for SDK maintainers to ship
migration support and one for downstream adoption. Core Maintainers may leave a feature Deprecated
for longer; twelve months is the minimum.

### Relationship to SEP-1400 (Semantic Versioning)

[SEP-1400][sep-1400] proposes replacing date-based revision identifiers with semantic versioning.
The two proposals address different questions: SEP-1400 is about how revisions are numbered, and
this SEP is about how features within a revision are retired. This SEP measures the removal window
from a revision *release* rather than from a revision *identifier*, so it does not depend on the
identifier scheme; it applies unchanged whether revisions are dated or semantically versioned.

### Consensus

Direction was agreed at the [NYC maintainer meeting (March 31, 2026)][nyc-2026-03-31] and confirmed
at the [April 1, 2026 Core Maintainer meeting][cm-2026-04-01], which recorded "formal versioning
status and SDK deprecation cycle (direction agreed, mechanics TBD)." Community demand is visible in
[discussion #2177][disc-2177] (asking when SSE removal will happen) and [discussion
\#1980][disc-1980] (asking to sunset a backwards-compatibility requirement that has outlived its
purpose).

## Backward Compatibility

This SEP introduces a process and does not change protocol behavior. The
[Transition](#transition) section assigns a Deprecated state and an earliest removal to two
features that are already informally deprecated. Neither had a stated removal date, so making the
timeline explicit (a three-month grace period for features the ecosystem has already had more than
a year to migrate away from) does not shorten any commitment implementers were given.

## Security Implications

None identified. This is a governance change with no new protocol surface, transport,
authentication flow, or trust boundary. A defined deprecation path has an indirect security
benefit: it gives the project a predictable mechanism for retiring features that are later found to
be unsafe, which is what the [Expedited removal](#expedited-removal) clause is for.

## Reference Implementation

This SEP defines a process and has no reference implementation. The specification edits that apply
the policy to the two existing informal deprecations are described in [Transition](#transition) and
land directly in `draft/` when this SEP reaches Final.

***

## Open Questions

* **Specification revision support window.** The NYC meeting also discussed how long Tier 1 SDKs
  must support a given specification *revision* (as distinct from a feature within one). That
  policy belongs in an amendment to [SEP-1730][sep-1730], but it determines whether the deprecation
  window in this policy is observable in practice. If a Tier 1 SDK supports only the latest
  revision, a consumer that updates the SDK between releases can move directly from one that
  predates the deprecation to one that postdates the removal, never seeing the Deprecated marker
  in [Tier 1 SDK obligations](#tier-1-sdk-obligations). Requiring Tier 1 SDKs to support all
  revisions released as Current within a trailing window at least equal to the twelve-month
  deprecation floor closes that gap. The SEP-1730 amendment should be pursued alongside this SEP.
* **Telemetry source for the "negligible adoption" criterion.** The policy permits deprecation on
  adoption grounds, but the project has no shared telemetry today. Until one exists, this criterion
  relies on SDK maintainer attestation.
* **Feature maturity tiers.** This SEP applies a uniform twelve-month floor to every Active
  feature. The [Kubernetes deprecation policy][k8s-deprecation] uses alpha/beta/GA tiers with
  shorter windows for less mature features, which would have allowed the JSON-RPC batching reversal
  cited in [Motivation](#motivation) without a year-long deprecation. Whether MCP should adopt an
  Experimental tier with a shorter or zero window is left for a follow-up SEP.
* **Wire-level deprecation signal.** [Tier 1 SDK obligations](#tier-1-sdk-obligations) puts the
  deprecation warning into official SDKs; implementers that do not use one and do not read the
  changelog still receive no warning before removal. A wire-level signal (for example a `_meta`
  deprecation field on responses, comparable to the Kubernetes `Warning` header) would close that
  gap but is a Standards Track change outside the scope of this Process SEP.

[transports-compat]: https://modelcontextprotocol.io/specification/draft/basic/transports#backwards-compatibility

[sampling-includecontext]: https://modelcontextprotocol.io/specification/draft/client/sampling

[versioning]: https://modelcontextprotocol.io/docs/learn/versioning

[design-principles]: https://modelcontextprotocol.io/community/design-principles

[sep-guidelines]: https://modelcontextprotocol.io/community/sep-guidelines

[governance-decisions]: https://modelcontextprotocol.io/community/governance#decision-process

[sep-1730]: https://modelcontextprotocol.io/seps/1730-sdks-tiering-system

[sep-1730-relegation]: https://modelcontextprotocol.io/seps/1730-sdks-tiering-system#tier-relegation-process

[sep-1400]: https://github.com/modelcontextprotocol/modelcontextprotocol/issues/1400

[issue-1540]: https://github.com/modelcontextprotocol/modelcontextprotocol/issues/1540

[sep-2577]: https://modelcontextprotocol.io/seps/2577-deprecate-roots-sampling-and-logging

[nyc-2026-03-31]: https://github.com/modelcontextprotocol/modelcontextprotocol/discussions/2547

[cm-2026-04-01]: https://github.com/modelcontextprotocol/modelcontextprotocol/discussions/2536

[disc-2177]: https://github.com/modelcontextprotocol/modelcontextprotocol/discussions/2177

[disc-1980]: https://github.com/modelcontextprotocol/modelcontextprotocol/discussions/1980

[k8s-deprecation]: https://kubernetes.io/docs/reference/using-api/deprecation-policy/

[nodejs-deprecation]: https://nodejs.org/api/deprecations.html

[rfc-8996]: https://www.rfc-editor.org/rfc/rfc8996