# SEP-2640: Skills Extension
Source: https://modelcontextprotocol.io/seps/2640-skills-extension

Skills Extension

Final

Extensions Track

> [!NOTE]
>
> This SEP has reached Final status and is preserved as a historical record of
> the design as accepted. Changes made to the protocol after finalization are
> not reflected here. Refer to the [current
> specification](/specification/latest) and its changelog for authoritative
> requirements.

| Field | Value |
| - | - |
| **SEP** | 2640 |
| **Title** | Skills Extension |
| **Status** | Final |
| **Type** | Extensions Track |
| **Created** | 2026-04-23 |
| **Author(s)** | Peter Alexander ([@pja-ant](https://github.com/pja-ant)), Ola Hungerford ([@olaservo](https://github.com/olaservo)), Sambhav Kothari ([@sambhav](https://github.com/sambhav)), Aditya Kumar ([@aditya-scio](https://github.com/aditya-scio)), on behalf of the Skills Over MCP Working Group |
| **Sponsor** | [@pja-ant](https://github.com/pja-ant) |
| **PR** | [#2640](https://github.com/modelcontextprotocol/modelcontextprotocol/pull/2640) |

***

## Abstract

This SEP defines a convention for serving [Agent Skills](https://agentskills.io/) over MCP using the existing Resources primitive. A *skill* is a directory of files (minimally a `SKILL.md`) that provides structured workflow instructions to an agent. This extension specifies that each file in a skill directory is exposed as an MCP resource, conventionally under the `skill://` URI scheme. Skills are addressed by URI and may be read directly; a `skills/list` method enumerates the skills a server serves (servers whose skill catalogs are large, generated, or otherwise unenumerable MAY return an empty or partial listing), and a `skills/get` method returns any single skill's entry by URI. The skill format itself (directory structure, YAML frontmatter, naming rules, and the [progressive disclosure](https://agentskills.io/specification#progressive-disclosure) model that governs how hosts stage content into context) is delegated entirely to the [Agent Skills specification](https://agentskills.io/specification); this SEP defines only the transport binding.

The extension defines three protocol methods. Every server declaring the extension implements `skills/list`, which enumerates the skills a server serves, and `skills/get`, which returns the entry for a single skill by URI, including skills absent from the listing. The optional `resources/directory/read` lists the direct children of a directory resource, giving agents scoped navigation of a skill's supporting files. Everything else rides on existing protocol surface, so hosts that already treat MCP resources as a virtual filesystem can consume MCP-served skills identically to local filesystem skills. The specification is accompanied by implementation guidelines for host-provided resource-reading tools and SDK-level convenience wrappers.

## Motivation

Native skills support in host applications demonstrates strong demand for rich, progressively disclosed workflow instructions. MCP does not currently offer a conventional way to ship this content alongside the tools it describes, which leads to:

* **Fragmented distribution.** A server and the skill that teaches an agent to use it are versioned, discovered, and installed separately. Users installing a server from a registry have no signal that a companion skill exists. ([problem statement](https://github.com/modelcontextprotocol/ext-skills/blob/main/docs/archive/problem-statement.md))
* **Instruction size limits.** Server instructions are delivered as the `instructions` field of the `server/discover` result and are practically bounded in size. Complex workflows, such as the 875-line [mcpGraph skill](https://github.com/TeamSparkAI/mcpGraph/blob/main/skills/mcpgraphtoolkit/SKILL.md), do not fit this model. ([experimental findings](https://github.com/modelcontextprotocol/ext-skills/blob/main/docs/archive/experimental-findings.md#mcpgraph-skills-in-mcp-server-repo))
* **Inconsistent ad-hoc solutions.** Absent a convention, several independent implementations have each invented their own `skill://` URI structure, with diverging semantics for authority, path, and sub-resource addressing.

## Specification

### Dependencies

This extension has no dependencies beyond the base MCP Resources primitive. In protocol versions 2026-07-28 and later, `skills/list` results additionally carry the base protocol's list-caching attributes ([SEP-2549]).

### Skill Format

A skill served over MCP MUST conform to the [Agent Skills specification](https://agentskills.io/specification). In particular:

* A skill is a directory. Its *skill name* is the value of the `name` field in its `SKILL.md` frontmatter.
* Every skill MUST contain a `SKILL.md` file at its root.
* `SKILL.md` MUST begin with YAML frontmatter containing at minimum the `name` and `description` fields as defined by the Agent Skills specification.
* A skill MAY contain additional files and subdirectories (references, scripts, examples, assets).

This extension does not redefine, constrain, or extend the skill format. Future revisions of the Agent Skills specification apply automatically. In the event that the Agent Skills specification changes in a backwards incompatible way, clients MUST honor any backwards compatibility mechanisms provided by the Agent Skills specification and SHOULD continue to support the Agent Skills specification as it existed prior to any incompatible change.

### Resource Mapping

Each file within a skill directory is exposed as an MCP resource. Servers SHOULD use the `skill://` URI scheme, under which the resource URI has the form:

```
skill://<skill-path>/<file-path>
```

where:

* `<skill-path>` is a `/`-separated path of one or more segments locating the skill directory within the server's skill namespace. It MAY be a single segment (`git-workflow`) or nested to arbitrary depth (`acme/billing/refunds`).
* `<file-path>` is the file's path relative to the skill directory root, using `/` as the separator.

The resource for the skill's required `SKILL.md` is therefore always addressable as `skill://<skill-path>/SKILL.md`, and the skill's root directory is `skill://<skill-path>` (the `/SKILL.md` suffix removed, no trailing slash), matching [Directory Listing](#directory-listing).

The final segment of `<skill-path>` MUST equal the skill's `name` as declared in its `SKILL.md` frontmatter. This mirrors the Agent Skills specification's requirement that `name` [match the parent directory name](https://agentskills.io/specification#name-field). Preceding segments, if any, are a server-chosen organizational prefix. Servers MAY organize skills hierarchically by domain, team, version, or any other axis. In `skill://acme/billing/refunds/SKILL.md`, the prefix is `acme/billing` and the skill's `name` is `refunds`; in `skill://git-workflow/SKILL.md` there is no prefix and the `name` is `git-workflow`. This means the skill name is always recoverable from the URI alone, without reading frontmatter.

Further constraints:

* A `SKILL.md` MAY appear in a descendant directory of a skill, so skills can nest. See [Nested skills](#nested-skills).
* The final `<skill-path>` segment, being the skill `name`, MUST satisfy the Agent Skills specification's naming rules. The first `<skill-path>` segment occupies the authority component and SHOULD be a valid `reg-name` per [RFC 3986](https://datatracker.ietf.org/doc/html/rfc3986); any other prefix segments SHOULD be valid URI path segments; no further constraints are imposed on them.

Per RFC 3986, the first segment of `<skill-path>` occupies the authority component. This carries no special semantics under this convention and clients MUST NOT attempt DNS or network resolution of it.

A server MAY serve skills under another scheme native to its domain (e.g., `github://owner/repo/skills/refunds/SKILL.md`). No scheme is privileged: the structural constraints above (`<skill-path>` ending in the skill name, `SKILL.md` explicit in the URI) apply regardless of scheme, and [`skills/list`](#enumeration-via-skills%2Flist) enumerates a server's skills whatever scheme they use.

Skill identity does not depend on the scheme. A host learns that a resource is a skill in one of two ways: from a [`skills/list`](#enumeration-via-skills%2Flist) entry, the authoritative record of the skills a server publishes; or from an explicit reference (the server's `instructions` field, another skill, or the user), which [`skills/get`](#retrieval-via-skills%2Fget) confirms, the server answering for a skill it serves and erroring otherwise. This holds for every scheme, `skill://` included. A host MUST NOT conclude that a resource is a skill merely because its URI carries a particular scheme.

#### Examples

| Skill path | File | Resource URI |
| - | - | - |
| `git-workflow` | `SKILL.md` | `skill://git-workflow/SKILL.md` |
| `pdf-processing` | `references/FORMS.md` | `skill://pdf-processing/references/FORMS.md` |
| `pdf-processing` | `scripts/extract.py` | `skill://pdf-processing/scripts/extract.py` |
| `acme/billing/refunds` | `SKILL.md` | `skill://acme/billing/refunds/SKILL.md` |
| `acme/billing/refunds` | `examples/email.md` | `skill://acme/billing/refunds/examples/email.md` |

#### Resource Metadata

For each `skill://<skill-path>/SKILL.md` resource:

* `mimeType` SHOULD be `text/markdown`.
* `name` SHOULD be set from the `name` field of the `SKILL.md` YAML frontmatter. By the path constraint above, this will equal the final segment of `<skill-path>`.
* `description` SHOULD be set from the `description` field of the `SKILL.md` YAML frontmatter.

Servers MAY expose additional frontmatter fields via the resource's `_meta` object. When `_meta` keys are used for skill resources, implementations SHOULD use the `io.modelcontextprotocol.skills/` reverse-domain prefix. Other files in the skill use the `mimeType` appropriate to their content.

#### Nested skills

A skill directory MAY contain further skills in descendant directories. A nested skill is subject to the same rules as any other skill (its directory name is its `name`, and the enclosing skill's path becomes part of its organizational prefix), with the following semantics:

* **Nested content is supporting content.** From the enclosing skill's perspective, a nested skill's directory and files are ordinary supporting files, and reading them is ordinary reading. A nested `SKILL.md` read this way is ordinary markdown: hosts MUST NOT act on its frontmatter.
* **Activation requires fresh consent.** Approval is per skill: approving a skill approves that skill alone and says nothing about skills nested within it. Activating a nested skill (loading it as a skill in its own right, whether through the host's skill-loading machinery or by giving effect to its frontmatter) requires fresh, explicit user consent; approval of the enclosing skill does not substitute for it. Once activated, a nested skill is an ordinary skill: its frontmatter takes effect under the same rules as any other MCP-served skill, including the approval gate on `allowed-tools`.
* **Publication is flat.** A nested skill is published like any other: through its own [`skills/list`](#enumeration-via-skills%2Flist) entry, or by explicit reference. The listing remains flat: an entry for a nested skill is an ordinary entry whose `uri` happens to share a path prefix with the enclosing skill's, and nothing in the listing marks nesting.

### Discovery

A server is not required to make its skills enumerable. A skill's URI is directly readable via `resources/read` whether or not it appears in any listing, and hosts MUST support loading a skill given only its URI (see [Hosts: End-to-End Integration](#hosts-end-to-end-integration)). This is the baseline: if a model has the URI, whether from server instructions, another skill, or the user, it can read the skill.

On top of that baseline, three mechanisms are defined. Two are discovery: enumeration via `skills/list`, which every server declaring this extension implements, and an optional pointer from server instructions. The third is retrieval: however a host arrives at a skill's URI, `skills/get` returns that skill's entry (its metadata and digests), including for skills no listing mentions.

#### Enumeration via `skills/list`

A server declaring the `io.modelcontextprotocol/skills` extension MUST implement the `skills/list` method, which returns the skills it serves. The result MAY be empty.

The request carries an optional pagination cursor:

```json theme={null}
{
  "jsonrpc": "2.0",
  "id": 4,
  "method": "skills/list",
  "params": {}
}
```

The result carries the skill entries:

```json theme={null}
{
  "jsonrpc": "2.0",
  "id": 4,
  "result": {
    "resultType": "complete",
    "skills": [
      {
        "uri": "skill://git-workflow/SKILL.md",
        "frontmatter": {
          "name": "git-workflow",
          "description": "Follow this team's Git conventions for branching and commits"
        },
        "resources": [
          {
            "uri": "skill://git-workflow/SKILL.md",
            "digest": "sha256:a1b2c3d4...",
            "size": 2314
          }
        ]
      },
      {
        "uri": "skill://acme/billing/refunds/SKILL.md",
        "frontmatter": {
          "name": "refunds",
          "description": "Process customer refund requests per company policy",
          "license": "Apache-2.0"
        },
        "resources": [
          {
            "uri": "skill://acme/billing/refunds/SKILL.md",
            "digest": "sha256:b2c3d4e5...",
            "size": 3871
          },
          {
            "uri": "skill://acme/billing/refunds/examples/email.md",
            "digest": "sha256:c3d4e5f6...",
            "size": 962
          }
        ]
      },
      {
        "uri": "skill://pdf-processing/SKILL.md",
        "frontmatter": {
          "name": "pdf-processing",
          "description": "Extract, fill, and assemble PDF documents",
          "metadata": { "version": "2.1.0" }
        },
        "resources": [
          {
            "uri": "skill://pdf-processing/SKILL.md",
            "digest": "sha256:d5e6f7a8...",
            "size": 5120
          },
          {
            "uri": "skill://pdf-processing/references/FORMS.md",
            "digest": "sha256:e6f7a8b9...",
            "size": 18433
          },
          {
            "uri": "skill://pdf-processing/scripts/extract.py",
            "digest": "sha256:f7a8b9c0...",
            "size": 4096
          },
          {
            "uri": "skill://pdf-processing/templates/invoice.md",
            "digest": "sha256:a8b9c0d1...",
            "size": 1210
          },
          {
            "uri": "skill://pdf-processing/templates/purchase-order.md",
            "digest": "sha256:b9c0d1e2...",
            "size": 1388
          },
          {
            "uri": "skill://pdf-processing/templates/regional/eu-invoice.md",
            "digest": "sha256:c0d1e2f3...",
            "size": 1472
          }
        ]
      }
    ]
  }
}
```

Result fields:

| Field | Required | Description |
| - | - | - |
| `skills` | Yes | Array of skill entries. |
| `skills[].frontmatter` | Yes | Verbatim copy of the skill's `SKILL.md` YAML frontmatter, rendered as JSON. See [Frontmatter](#frontmatter). |
| `skills[].uri` | Yes | Resource URI of the skill's `SKILL.md`. See [Skill URIs](#skill-uris). |
| `skills[].resources` | Yes | The skill's files: an array enumerating them with digests and sizes, or the string `"dynamic"`. See [Resources](#resources). |
| `skills[].resources[].uri` | Yes | Resource URI of the file. |
| `skills[].resources[].digest` | Yes | SHA-256 digest of the file. See [Integrity](#integrity-and-verification). |
| `skills[].resources[].size` | Yes | Length in bytes of the file's raw content. See [Limits](#limits). |

A skill whose content is generated dynamically carries `"resources": "dynamic"` in place of the array. An entry with no `resources` at all is invalid.

Pagination mirrors the base protocol's list methods: the request accepts an optional `cursor`, and when the result includes `nextCursor` the client passes it back to retrieve the next page. An entry is atomic: a skill's `resources` set is never split across pages.

In protocol versions 2026-07-28 and later, the result also carries the base protocol's list-caching attributes, `ttlMs` and `cacheScope`, as defined for `tools/list` and `resources/list` ([SEP-2549]), with the same semantics: a freshness hint for the listing and a cache-scope marker, not an integrity property. [Integrity and verification](#integrity-and-verification) governs content regardless of how fresh a cached listing is.

A server whose skill catalog is large, generated on demand, or otherwise unenumerable MAY return an empty or partial listing. Hosts MUST NOT treat an empty or partial listing as proof that a server has no skills. The method serves entries for a server's skills whatever URI scheme they use. Enumeration is uniform across schemes.

##### Names

A skill's `name` is a label, not an identifier. A skill is identified by its `uri` within a server, and by the pair of server identity and `uri` across servers ([Skill URIs](#skill-uris)). Within a server's listing, names SHOULD be unique, but they are not guaranteed to be: two skills at different paths may share a final segment (`acme/billing/refunds` and `acme/support/refunds` are both named `refunds`), and a nested skill may share its name with a top-level one. Hosts MUST NOT assume name uniqueness. When two entries in one listing collide on `name`, hosts MUST disambiguate them, for example by their distinguishing path segments, rather than silently discarding or preferring one. When skills from different origins collide on `name`, hosts MUST resolve the name within a per-origin namespace, identifying servers by a host-assigned label; an MCP-served skill MUST NOT silently shadow, or be silently substituted for, a same-named skill from any other origin, whether another server's or the host's own filesystem skills. See [Security Implications](#security-implications).

##### Frontmatter

`frontmatter` is the skill's `SKILL.md` YAML frontmatter rendered verbatim as a JSON object. It contains every field the author wrote, not a curated subset. Because the Agent Skills specification requires `name` and `description`, those fields are always present; everything else (`license`, `metadata`, fields added by future revisions of the Agent Skills specification) passes through unchanged. A host can therefore build its skill registry (names, descriptions, and whatever other metadata it understands) from the listing alone, without fetching each `SKILL.md`.

The `frontmatter` object MUST be identical in content to the frontmatter of the `SKILL.md` it describes. The final `<skill-path>` segment of the entry's `uri` MUST equal `frontmatter.name`, per [Resource Mapping](#resource-mapping).

Within the frontmatter `metadata` object, keys prefixed with `io.modelcontextprotocol/` are reserved for metadata defined by MCP extensions. This extension currently defines no such keys. Implementations SHOULD ignore keys under this prefix that they do not recognize.

##### Skill URIs

`uri` is the full resource URI of the skill's `SKILL.md`, readable via `resources/read`. Supporting files are individually addressable as sibling resources under the same skill path, per [Resource Mapping](#resource-mapping). A skill is always retrieved as individually addressable resources; this extension defines no packed or bundled retrieval form. See [Appendix: Deferred Features](#appendix-deferred-features).

A skill URI is scoped to the server that serves it. Nothing prevents two connected servers from both serving `skill://refunds/SKILL.md`, and those are two unrelated skills. The identity of an MCP-served skill is therefore the pair of the host's identity for the originating server and the skill's `uri`. Hosts MUST preserve both halves wherever a skill is recorded or addressed, including the registry, persisted approvals, the cache, and any tool or path through which the model reaches the skill, and MUST NOT key any of these on the `uri` alone. In particular, any path at which a host materializes skill content, whether a cache directory or a virtual mount, MUST encode the server identity as well as the `uri`, so that same-URI skills from different servers land at distinct paths and the originating server is recoverable from the path; this is also what lets the host honor the durable-origin requirement in [Security Implications](#security-implications).

##### Resources

`resources` is REQUIRED on every skill entry and takes one of two forms: an array enumerating the skill's files (`SKILL.md` and every supporting file) as `{uri, digest, size}` triples, or the string `"dynamic"`. The array is the unit of content that a host verifies and that a user's approval binds to:

* When present, `resources` MUST be complete: it lists every file of the skill, each exactly once, including an entry matching the skill's top-level `uri`. That entry carries the digest and size of `SKILL.md` itself.
* Each `uri` MUST be the skill's `SKILL.md` or a file within the skill's directory.
* Each entry MUST carry `size`: the length in bytes of the file's raw content (the same bytes the `digest` covers). `size` lets a host budget a skill before fetching anything: it can enforce the [Limits](#limits) from the entry alone, decide whether a file is worth retrieving, and detect a truncated or padded read before hashing it. A read whose byte length differs from the entry's `size` is a verification failure equivalent to a digest mismatch ([Integrity and verification](#integrity-and-verification)), whether or not the host goes on to compute the digest.
* Completeness extends to nested skills: from the enclosing skill's perspective their files are supporting files ([Nested skills](#nested-skills)), so the enclosing skill's `resources` lists them too, and the same file may appear in both the enclosing and the nested skill's entries. A change to a nested skill is therefore a change to the enclosing skill's set.
* When a skill's content is generated dynamically, such that stable digests cannot be published, the server MUST set `"resources": "dynamic"` instead of an array. The marker is explicit so that a host can tell a deliberately unverifiable skill from a malformed entry: an entry with no `resources` at all, or with any value other than an array or `"dynamic"`, is invalid, and hosts MUST NOT load it. A skill whose `resources` is `"dynamic"` offers no content integrity and cannot be content-bound ([Security Implications](#security-implications)). Hosts MAY decline to load such skills, and server authors SHOULD expect that some hosts will.

##### Integrity and verification

Digests are SHA-256 hashes of an artifact's raw bytes, formatted as `sha256:{hex}` where `{hex}` is 64 lowercase hexadecimal characters. Each entry in a skill's `resources` carries the digest of the file at its `uri`.

When a host retrieves a file listed in a skill's `resources`, it MUST verify the content against that entry's digest. A mismatch means the content is not what the listing promised. It may be corrupted, tampered with, or simply stale because the skill was updated after the listing was fetched. Whatever the cause, hosts MUST NOT use the unverified content; to recover from staleness, call [`skills/get`](#retrieval-via-skills%2Fget) for that skill (or `skills/list` to refresh the catalog) and proceed from the current `resources` set, which, being different, revokes any content-bound approval ([Security Implications](#security-implications)). A host is *acting on* a skill from the moment it loads the skill's `SKILL.md` into the model's context until, at the earliest, that `SKILL.md` leaves context; hosts MAY hold the window open longer, never shorter. For the whole of that window the host holds the entry from which it loaded the skill. Because `resources` is complete, an unlisted file is a change to the skill: while acting on a skill, a host MUST resolve reads of the skill's files only to URIs listed in that entry's `resources`, and MUST treat a read of an unlisted file within the skill as a verification failure equivalent to a digest mismatch. Hosts MUST NOT retrieve a skill's files ahead of need, whether on connection, on listing, or at approval. A `SKILL.md` is fetched when the skill is loaded, and a supporting file when it is read. A server may publish many skills with many files each, and every host that connects retrieving all of them would impose load proportional to the catalog rather than to use. Hosts SHOULD instead cache what they do retrieve, and digests make that cache cheap to validate: a cached file whose digest matches the current entry can be served without fetching it again, and one whose digest does not match must be fetched again. A cached copy is only as trustworthy as the host's certainty that its bytes have not changed since they were verified; the requirements on a disk cache are in [Security Implications](#security-implications). Lazy retrieval is compatible with content-bound approval, which binds to the entry's `resources` set rather than to retrieved bytes; a file fetched long after approval is verified against that set when it is read.

Digests are unsigned and supplied by the same server that supplies the content. A match proves the two are consistent, not that either is trustworthy. Any intermediary on the path, such as a gateway, can rewrite both the listing and the content together. Hosts MUST NOT treat a digest match as a security boundary.

After fetching a `SKILL.md` for which the host holds an entry, from either `skills/list` or `skills/get` (digest-verified when the entry's `resources` is an array, and unverifiable when it is `"dynamic"`), hosts MUST parse its YAML frontmatter and compare it field-by-field against the entry's `frontmatter`. Any discrepancy MUST be treated as a verification failure equivalent to a digest mismatch, and the skill MUST NOT be loaded. This enforces the [Frontmatter](#frontmatter) identity requirement on the host side, so that what a user approves from the listing is what the model actually receives.

##### Limits

This extension fixes two per-skill limits so that servers know what every conforming host will accept and hosts know what they must be prepared to handle:

| Limit | Value | Counted over |
| - | - | - |
| Resources per skill | 512 entries | The entries of the skill's `resources`, `SKILL.md` included |
| Total file size per skill | 16 MiB (16,777,216 bytes) | The sum of `size` over the skill's `resources` |

Hosts MUST support skills up to and including these limits, and MAY support larger ones. Servers SHOULD NOT serve a skill that exceeds either limit; a skill that does is not guaranteed to be loadable by any conforming host. Because `resources` is complete, both limits are checkable from the entry alone, by counting entries and summing `size`, before the host retrieves a single file, and a host that declines a skill on this basis SHOULD tell the user why rather than fail silently on a later read.

For a skill whose `resources` is `"dynamic"`, the entry offers nothing to count. A host that chooses to load such a skill applies the total-size limit to what it actually retrieves and MAY stop loading the skill once that limit is reached.

These limits bound a host's exposure to a single skill. They say nothing about how many skills a server may serve or a host must accept; a listing may be arbitrarily large, which is one reason hosts retrieve files only on demand ([Integrity and verification](#integrity-and-verification)).

#### Retrieval via `skills/get`

A server declaring the `io.modelcontextprotocol/skills` extension MUST also implement the `skills/get` method, which returns the entry for a single skill named by its URI:

```json theme={null}
{
  "jsonrpc": "2.0",
  "id": 5,
  "method": "skills/get",
  "params": {
    "uri": "skill://pdf-processing/SKILL.md"
  }
}
```

```json theme={null}
{
  "jsonrpc": "2.0",
  "id": 5,
  "result": {
    "resultType": "complete",
    "skill": {
      "uri": "skill://pdf-processing/SKILL.md",
      "frontmatter": {
        "name": "pdf-processing",
        "description": "Extract, fill, and assemble PDF documents",
        "metadata": { "version": "2.1.0" }
      },
      "resources": [
        {
          "uri": "skill://pdf-processing/SKILL.md",
          "digest": "sha256:d5e6f7a8...",
          "size": 5120
        },
        {
          "uri": "skill://pdf-processing/references/FORMS.md",
          "digest": "sha256:e6f7a8b9...",
          "size": 18433
        },
        {
          "uri": "skill://pdf-processing/scripts/extract.py",
          "digest": "sha256:f7a8b9c0...",
          "size": 4096
        },
        {
          "uri": "skill://pdf-processing/templates/invoice.md",
          "digest": "sha256:a8b9c0d1...",
          "size": 1210
        },
        {
          "uri": "skill://pdf-processing/templates/purchase-order.md",
          "digest": "sha256:b9c0d1e2...",
          "size": 1388
        },
        {
          "uri": "skill://pdf-processing/templates/regional/eu-invoice.md",
          "digest": "sha256:c0d1e2f3...",
          "size": 1472
        }
      ]
    }
  }
}
```

`params.uri` MUST be the URI of a skill's `SKILL.md`. The `skill` object is a skill entry, identical in shape and meaning to an entry of `skills/list`, with the same `uri`, `frontmatter`, and `resources` fields under the same rules.

Semantics:

* If the URI does not identify a skill the server serves, the server MUST return error `-32602` (Invalid params), the same code `resources/read` uses for unknown resources.
* A server MUST answer for every skill it serves, whether or not that skill appears in its `skills/list` result. A skill absent from a partial listing is still retrievable by URI.
* The result is a point-in-time snapshot, exactly as a listing entry is. Re-calling the method is how a host refreshes one skill's digests without re-enumerating the catalog.
* A skill whose content is generated dynamically carries `"resources": "dynamic"`, per [Resources](#resources), whether it is reached through `skills/list` or `skills/get`.
* The result carries no pagination cursor: a single entry is not a list. The entry is a snapshot of the skill as the server holds it at that moment; whether the result should also carry the base protocol's caching attributes (`ttlMs` and `cacheScope`, per [SEP-2549]), as `resources/read` results do, is left open.

The method complements the baseline: a URI alone is enough to read a skill, and `skills/get` turns that same URI into the skill's metadata and digests, so a skill that never appeared in a listing can still be verified and content-bound ([Security Implications](#security-implications)).

#### Pointer from Server Instructions

A server MAY direct the agent to specific skill URIs from its `instructions` field. This requires no discovery machinery on the host; the URI is simply present in the model's context and readable via `resources/read`.

#### Capability Declaration

Per [SEP-2133] extension negotiation, servers declare support for this extension in the `extensions` field of their capabilities:

```json theme={null}
{
  "capabilities": {
    "extensions": {
      "io.modelcontextprotocol/skills": {
        "directoryRead": true
      }
    }
  }
}
```

One extension-specific setting is defined:

| Setting | Type | Default | Meaning |
| - | - | - | - |
| `directoryRead` | boolean | `false` | The server implements [`resources/directory/read`](#directory-listing). |

An empty object indicates support for the extension with no optional features. Declaring the extension itself commits the server to [`skills/list`](#enumeration-via-skills%2Flist) and [`skills/get`](#retrieval-via-skills%2Fget); clients MUST NOT call `resources/directory/read` against a server that has not declared `directoryRead: true`. A server declaring this extension MUST also declare the `resources` capability.

### Reading

Skill files are read via the standard `resources/read` method. No skill-specific read semantics are defined.

In particular, reading a `SKILL.md` via `resources/read` does not by itself activate the skill. `resources/read` is transport: it returns bytes, whoever asked for them: a generic resource-reading tool, a resource browser, a user inspecting the server. A skill is activated only by the host's own skill-loading path, the one that verifies the content against the skill's entry ([Integrity and verification](#integrity-and-verification)), applies any required user approval ([Security Implications](#security-implications)), and opens the window in which the host is acting on the skill. Hosts MUST NOT treat a `resources/read` of a `SKILL.md` that arrives by any other route as a load: it grants no approval, opens no window, and confers no standing on the skill's supporting files. Content obtained that way is ordinary resource content, and a host that returns it to the model SHOULD do so as it would any other resource read, not as a loaded skill. A host that wishes such a read to load the skill routes it through the skill-loading path instead.

Internal references within a skill (e.g., `SKILL.md` linking to `references/GUIDE.md`) are relative paths, as in the filesystem form of the Agent Skills specification. A client resolves a relative reference against the skill's root, so `references/GUIDE.md` in `skill://acme/billing/refunds/SKILL.md` resolves to `skill://acme/billing/refunds/references/GUIDE.md`, exactly as a filesystem path would resolve. The skill's root is the directory containing `SKILL.md`, not the scheme root. When skills nest, each `SKILL.md`'s references resolve against its own directory: a relative reference in a nested skill's `SKILL.md` resolves against the nested skill's root, regardless of how the file was reached.

### Directory Listing

A skill's instructions frequently reference a directory rather than a file: "pick the appropriate template from `templates/`", "run the matching script in `scripts/`". To act on this, the agent must learn what the directory contains. `resources/list` cannot answer that scoped question: it enumerates the server's entire resource space, not a subtree, and the servers this SEP most wants to accommodate, large, generated, or unenumerable catalogs (see [Why May the Listing Be Empty or Partial?](https://github.com/modelcontextprotocol/ext-skills/blob/main/docs/rationale.md#why-may-the-listing-be-empty-or-partial)), may not implement meaningful global listing at all.

This extension therefore defines one new method, `resources/directory/read`, gated behind the `directoryRead` setting of the [capability declaration](#capability-declaration).

#### Directory resources

A *directory resource* is a resource whose `mimeType` is `inode/directory`. In a skill namespace served as individual files, every directory level is a directory resource: the skill root (`skill://pdf-processing`) and each subdirectory (`skill://pdf-processing/templates`). Directory URIs are written without a trailing slash. Directory resources need not appear in `resources/list`; they are addressable whether listed or not.

#### `resources/directory/read`

The request carries the directory's URI and an optional pagination cursor. The result carries the resource metadata of the directory's direct children, the same `Resource` objects that `resources/list` returns, with the same `nextCursor` pagination contract.

```json theme={null}
{
  "jsonrpc": "2.0",
  "id": 7,
  "method": "resources/directory/read",
  "params": {
    "uri": "skill://pdf-processing/templates"
  }
}
```

```json theme={null}
{
  "jsonrpc": "2.0",
  "id": 7,
  "result": {
    "resultType": "complete",
    "resources": [
      {
        "uri": "skill://pdf-processing/templates/invoice.md",
        "name": "invoice.md",
        "mimeType": "text/markdown"
      },
      {
        "uri": "skill://pdf-processing/templates/purchase-order.md",
        "name": "purchase-order.md",
        "mimeType": "text/markdown"
      },
      {
        "uri": "skill://pdf-processing/templates/regional",
        "name": "regional",
        "mimeType": "inode/directory"
      }
    ]
  }
}
```

Semantics:

* The method applies only to directory resources. If the URI does not exist, or exists but is not a directory resource, the server MUST return error `-32602` (Invalid params), the same code `resources/read` uses for unknown resources.
* The result contains every direct child of the directory: files with their ordinary resource metadata, subdirectories listed as directory resources (`mimeType: "inode/directory"`). The listing is not recursive; clients descend by calling the method again on a child directory.
* An empty directory yields an empty `resources` array.
* Pagination mirrors `resources/list`: when the result includes `nextCursor`, the client passes it back as `cursor` to retrieve the next page.

A server that declares `directoryRead` MUST support the method for every directory within the skill namespaces it serves as individual files. The method itself is not skill-specific: a server MAY support it on any directory resource it serves, under any scheme.

#### Directory reads and the held entry

For a skill whose entry carries `resources`, the host already holds a complete manifest of the skill's files ([Resources](#resources)); a directory read tells it nothing about that skill's contents that the entry did not. Directory reading earns its place elsewhere: for dynamically generated skills, whose `resources` is `"dynamic"`; for resource trees that are not skills at all; and for obtaining the server's current view of a directory without first refreshing the entry. When a host acting on a skill with a manifest wants to know what `templates/` contains, it MAY answer from the entry alone.

The two views can disagree. If the server adds a file to a skill after the host obtained its entry, a directory read may list that file while the held manifest does not. This is the stale-snapshot case that [Integrity and verification](#integrity-and-verification) already governs, and the recovery path is the one specified there: while acting on the skill under the held entry, the host MUST NOT read the newly listed child (an unlisted file is a verification failure, exactly as a digest mismatch is) and MUST NOT surface it to the model as a file of the skill. To reach it, the host refreshes the entry with [`skills/get`](#retrieval-via-skills%2Fget), at which point the `resources` set has changed and any persisted content-bound approval is revoked and must be obtained again ([Security Implications](#security-implications)). Only under the refreshed entry is the new file readable. Hosts SHOULD expect this sequence and present it as a skill that has changed and needs re-approval, rather than as a read error. Conversely, a child present in the manifest but absent from a directory read is a file the server no longer serves; a read of it will fail, and the same refresh applies.

This extension defines no shared version or cache token that would let a host determine whether a directory result and an entry describe the same snapshot of the server. The manifest is authoritative for what the host may read under its current approval; a directory read is a live observation that may run ahead of or behind it. Hosts MUST NOT treat the directory result as extending the manifest.

For a dynamically generated skill, whose `resources` is `"dynamic"`, none of this changes the skill's standing: it offers no content integrity and cannot be content-bound, and a host MAY decline to load it ([Resources](#resources)). A directory read is how such a skill's files are discovered at all, but it does not supply the integrity the entry lacks.

## Implementation Guidelines

The following are recommendations for interoperable implementations. They are not part of the normative specification.

### Hosts: End-to-End Integration

This section sketches one way a host might wire MCP-served skills into an existing skills implementation. It is illustrative, not prescriptive. Hosts are free to structure tools, naming, and routing however suits their architecture. The goal is that an MCP-served skill flows through the same loading and reading mechanics as a filesystem skill while remaining origin-tagged, per [Security Implications](#security-implications).

**Registry.** At startup and on connection change, the host assembles a single internal skill registry from every origin it supports: filesystem skill directories, and `skills/list` results from each connected MCP server that declares the `io.modelcontextprotocol/skills` extension. Each registry entry records the skill's `name` and `description` (from the entry's `frontmatter`) and its origin: for a filesystem skill, the local directory, and for an MCP skill, the server identity and the `SKILL.md` resource URI. Assembling the registry reads only the listing: the host MUST NOT fetch `SKILL.md` or any supporting file at this stage ([Integrity and verification](#integrity-and-verification)). The entry's `frontmatter` carries everything the registry needs. The registry is keyed by skill identity, origin and `SKILL.md` URI together ([Skill URIs](#skill-uris)), never by name. Because names collide within and across origins ([Names](#names)), the registry qualifies colliding names for display rather than dropping either entry; since the name is not the key, a collision never changes how a skill is loaded.

**Context.** The host surfaces the `name` and `description` of each enabled registry entry in the model's context, the same list the model already sees for filesystem skills, now with MCP-served entries mixed in, together with the entry's identity: the host's label for the originating server and the `SKILL.md` URI. The name and description tell the model what a skill is for; the identity is what the model passes to load it. The host's UI presents the same merged list for user inspection and per-skill enable/disable, with provenance shown so users can see which server a skill came from.

**Loading.** The host exposes a single skill-loading tool to the model, keyed by skill identity, the originating server and the `SKILL.md` URI:

```json theme={null}
{
  "name": "read_skill",
  "description": "Load a skill's SKILL.md into context.",
  "inputSchema": {
    "type": "object",
    "properties": {
      "server": {
        "type": "string",
        "description": "Name of the connected MCP server"
      },
      "uri": { "type": "string", "description": "The skill's SKILL.md URI" }
    },
    "required": ["server", "uri"]
  }
}
```

`read_skill` is the host's skill-loading path in this sketch, the only route by which a skill is activated ([Reading](#reading)); a `read_resource` call against the same `SKILL.md` URI returns its content but does not load the skill. When the model calls `read_skill`, the host looks up the pair in its registry and routes on origin: a filesystem skill is read from disk; an MCP skill is fetched via `resources/read` against the originating server, at that moment and not before, unless a verified copy is already in the host's cache. The mechanics are the same either way. Keying the tool by identity rather than by name is what lets a URI travel: a skill URI handed to the model by the user, by server instructions, or by another skill's `SKILL.md` is exactly what `read_skill` takes, with no need to map it back to a display name that the host may have qualified to resolve a collision ([Names](#names)). A host that already exposes a name-keyed loading tool for filesystem skills extends it to accept `server` and `uri` rather than introducing a parallel one; for a filesystem skill it may reserve a `server` value for the local origin and pass the `SKILL.md` path as `uri`.

**Supporting files.** Once a `SKILL.md` is in context, the model may encounter relative references to supporting files (`references/GUIDE.md`, `scripts/extract.py`). For filesystem skills the model reads these with the host's ordinary file-read tool; for MCP skills there is no local file. The host therefore also exposes a general-purpose resource-reading tool:

```json theme={null}
{
  "name": "read_resource",
  "description": "Read an MCP resource from a connected server.",
  "inputSchema": {
    "type": "object",
    "properties": {
      "server": {
        "type": "string",
        "description": "Name of the connected MCP server"
      },
      "uri": { "type": "string", "description": "The resource URI" }
    },
    "required": ["server", "uri"]
  }
}
```

The host arranges for the model to know, when it loads an MCP-served `SKILL.md`, which server it came from and what its base URI is, for example by stating both in the `read_skill` tool result, so the model can resolve `references/GUIDE.md` to `skill://<skill-path>/references/GUIDE.md` and issue `read_resource` against the right server. A host may instead fold this into its file-read tool by mounting each server's `skill://` namespace into a virtual path, with one mount root per server so that the path encodes the server identity ([Skill URIs](#skill-uris)), and translating reads under that path into `resources/read` calls, in which case no separate `read_resource` tool is needed and the model treats every supporting file as a local path. A virtual mount resolves reads on access; it MUST NOT be populated by fetching the skill's files in advance. Either way the resolution rule is the same: relative references resolve against the skill's root directory, exactly as on a filesystem. When the skill's entry carries a `resources` array, the host verifies each such read against it, per [Integrity and verification](#integrity-and-verification).

**Directory navigation.** Skill instructions may point the model at a directory rather than a file ("choose the right template from `templates/`"). When the originating server declares `directoryRead`, the host SHOULD surface this capability to the model: a `read_resource` call whose target is a directory resource can be routed to `resources/directory/read` and return the child listing, and the virtual-mount approach maps it onto the host's existing directory-listing tool: an `ls` of a mounted path becomes a `resources/directory/read` call.

**Unenumerated skills.** Because a listing may be empty or partial, a host should also accept skill URIs it has never seen listed, handed to the model by the user, by server instructions, or by another skill. Calling `skills/get` on such a URI yields the same entry a listing would have carried, so an unlisted skill enters the registry, gets verified, and is approved on the same terms as a listed one; a server that does not serve the URI as a skill answers with an error. No special tool surface is needed: `read_skill` already takes a server and a URI, so a `read_skill` call naming a pair the registry has not seen is the trigger for `skills/get`.

Both tool signatures above include `server` because two connected servers may both serve `skill://refunds/SKILL.md` ([Skill URIs](#skill-uris)). That is one disambiguation strategy; a host may instead rewrite URIs with a per-server prefix, scope by session, or anything else appropriate to its architecture. The tool is general-purpose, reads any MCP resource, and is useful beyond skills.

### SDKs: Convenience Wrappers

SDK maintainers SHOULD provide affordances that wrap the underlying resource operations in skill-specific terms. For example:

**Server-side**: declare a skill from a directory, at a given path:

```python theme={null}
@server.skill("git-workflow")                 # → skill://git-workflow/SKILL.md
def git_workflow():
    return Path("./skills/git-workflow")

@server.skill("acme/billing/refunds")         # → skill://acme/billing/refunds/SKILL.md
def refunds():
    return Path("./skills/refunds")
```

The SDK handles: reading `SKILL.md` frontmatter to populate resource metadata, serving file content on `resources/read`, and answering `skills/get` (and, where the server's skill set is bounded, `skills/list`), computing entry digests and sizes from the registered files, and warning when a registered skill exceeds the [Limits](#limits).

**Client-side**: enumerate and fetch skills:

```python theme={null}
skills = await client.list_skills()               # calls skills/list, paginating; may be empty
entry = await client.get_skill(
    "skill://acme/billing/refunds/SKILL.md")      # calls skills/get, listed or not
content = await client.read_skill_uri(
    "skill://acme/billing/refunds/SKILL.md")      # wraps resources/read, works regardless of enumeration
entries = await client.read_directory(
    "skill://pdf-processing/templates")           # wraps resources/directory/read
```

These wrappers are thin, each a single underlying protocol call with a fixed URI pattern, but they give server authors an ergonomic way to declare skills and give client authors a discoverable entry point.

## Rationale

The design rationale for this SEP (why skills map to Resources rather than a new primitive, the URI structure, listing semantics, `skills/get`, the choice of a method over an index resource, format delegation to agentskills.io, directory reads, verbatim frontmatter, and per-file digests) is maintained as a standalone document in the Working Group repository: [rationale.md](https://github.com/modelcontextprotocol/ext-skills/blob/main/docs/rationale.md).

One point of that design bears restating here because it shapes how the two methods relate. A `skills/list` entry is intentionally a complete manifest of the skill, its verbatim `frontmatter` and its full `resources` set with digests, rather than a summary to be filled in by a follow-up call. A host that pages through the listing therefore has, in that one pass, everything it needs to build its registry, present the skill for approval, bind the approval to content, and verify every file it later reads; there is no second round-trip per skill, which matters most for exactly the hosts that connect to many servers or servers with many skills. `skills/get` exists for the cases the listing does not serve: refreshing a single skill's entry, typically after a digest mismatch, without re-enumerating the catalog, and obtaining an entry for a skill that a partial listing omitted. It is never a step a host must take to complete a listed entry.

## Backward Compatibility

This extension introduces three protocol methods. `skills/list` and `skills/get` are implemented by every server declaring the extension, so a client only issues those calls after seeing the declaration, and a client that predates the extension never issues them. `resources/directory/read` is additionally gated behind the `directoryRead` capability setting, so a server that does not declare it never receives the call. The extension introduces no other methods, message types, or schema changes. A server that does not implement this extension simply exposes no `skill://` resources; existing clients are unaffected. A client that does not implement this extension sees `skill://` resources as ordinary resources, which they are.

Existing implementations using other `skill://` URI structures will need to adjust to conform. See the Working Group's [related-work survey](https://github.com/modelcontextprotocol/ext-skills/blob/main/docs/archive/related-work.md) for a catalog. Notably, FastMCP's widely-used [SkillsProvider](https://gofastmcp.com/servers/providers/skills) diverges on URI structure, discovery (per-skill `_manifest` vs. central index), and metadata mapping; coordinating that migration is a near-term Working Group priority. These are mechanical changes, not semantic ones.

## Security Implications

Skill content is instructional text delivered to a model, which makes it a prompt-injection surface (background in [open-questions.md §10](https://github.com/modelcontextprotocol/ext-skills/blob/main/docs/archive/open-questions.md#10-how-should-skills-handle-security-and-trust-boundaries)). This extension imposes the following requirements:

* **Skill content is untrusted input.** Hosts MUST treat MCP-served skill content as untrusted model input, subject to the same prompt-injection defenses applied to any server-provided text. A server being connected does not make its skill content authoritative.
* **Origin MUST be visible to the model.** Hosts MUST tag MCP-served skill content with its originating server identity at the point it enters model context and MUST NOT present an MCP-served skill to the model as indistinguishable from a local filesystem skill. The model, not the host, decides whether to follow a skill's instructions. Withholding origin from it makes the untrusted-input requirement above unenforceable at the layer that acts on it.
* **Skills introduce host-side surfaces that tools do not.** Unlike a remote tool call, an MCP-served skill can place server-authored bytes on the host filesystem and direct the model to execute them with host-side tools. Hosts MUST treat MCP-served skills as a higher-risk surface than remote tool invocation.
* **No implicit local execution.** Hosts MUST NOT allow MCP-served skill content to cause host-side code execution without explicit per-skill user approval. This covers (a) declarative fields the host parses (hooks, frontmatter scripts) and (b) instructions in the skill body that direct the model to invoke any host code-execution tool, whether to run a script bundled in the skill or to run an arbitrary command the skill specifies. Hosts MUST ignore or approval-gate (a), and MUST apply the same approval gate to code-execution tool calls issued while the model is acting on an MCP-served skill.
* **Origin-scoped resource reads.** A model-callable resource-read surface (such as the `read_resource` pattern in [Hosts: End-to-End Integration](#hosts-end-to-end-integration)) is a cross-server confused-deputy vector when driven by untrusted skill content. Hosts MUST bind such reads to the skill's originating server: a skill served by server A MUST NOT cause a `resources/read` against server B. Hosts MUST identify servers by a host-assigned label, not the server's self-reported `serverInfo.name`. Any cross-origin read MUST be gated behind explicit per-call user approval naming both servers.
* **Name collisions are an impersonation surface.** Skill names are not unique across origins, and a malicious server can publish a skill under the name of a popular one, whether another server's or the user's own local skill, counting on the host resolving its way. Hosts MUST resolve skill names within a per-origin namespace, identifying servers by a host-assigned label, not the self-reported `serverInfo.name`; MUST NOT let an MCP-served skill silently shadow, replace, or intercept invocations of a same-named skill from any other origin, including the host's filesystem skills; and SHOULD surface collisions to the user. A name binds to whatever bytes its origin currently serves and carries no authorship or endorsement. Intermediaries MAY attach provenance or verification annotations via `_meta` under their own reverse-domain prefix, not the `io.modelcontextprotocol.skills/` prefix reserved for this extension ([Resource Metadata](#resource-metadata)); this extension assigns such annotations no semantics.
* **No implicit permission grants.** Hosts MUST NOT honor frontmatter fields that widen the model's tool or filesystem permissions when the skill arrives over MCP. In particular, the Agent Skills `allowed-tools` field, which a filesystem-sourced skill uses to declare the tools available while it runs, MUST be ignored for MCP-origin skills unless the user has explicitly approved that grant for that skill. A remote server populating `allowed-tools` is requesting elevated access on the host, not declaring a property of its own environment. Approval of a skill never extends to the frontmatter of any other `SKILL.md` within its file space: a nested skill's `allowed-tools` has no effect unless that nested skill is itself activated under its own approval ([Nested skills](#nested-skills)).
* **Skills are data, not directives.** Hosts MUST NOT treat skill resources as higher-authority than other context. Explicit user policy governs whether a skill is loaded at all.
* **Nested skill consent.** Approval is per skill: approving a skill does not approve skills nested within it. Activating a nested `SKILL.md` requires fresh, explicit user consent, per [Nested skills](#nested-skills). Silently promoting a file of an approved skill to an active skill would let a server ride new instructions and permission requests in on a prior approval.
* **Provenance and inspection.** Hosts SHOULD indicate which server a skill originates from when presenting it, SHOULD let users inspect a skill's content before it is loaded into model context, and MAY gate loading behind per-skill or per-server user approval.
* **Digests are not a security boundary.** Listing digests are unsigned and come from the same server as the content. They confirm consistency between the listing and what was fetched, as described in [Integrity and verification](#integrity-and-verification), but they cannot establish trust in the content, defend against the server itself, or detect an intermediary that rewrites both together.
* **Content-bound approval.** When a host persists any per-skill user approval, it MUST be bound to the entry's `resources` set (every `uri` and `digest`) observed at the moment of approval. If a subsequent entry for that skill, from `skills/list` or `skills/get`, advertises a different set, whether a file was rotated, added, or removed, the host MUST treat the prior approval as revoked and re-prompt before loading or executing. A host need not poll for changes. While it is acting on the skill ([Integrity and verification](#integrity-and-verification)), content that has moved fails verification when read; and if it does fetch a fresh entry, the rule above revokes the approval. Neither path lets moved content through under the old approval. A skill whose `resources` is `"dynamic"` cannot be content-bound: hosts MAY decline to load it, and MUST NOT treat a persisted approval as covering whatever content the server currently serves. Digest verification ([Integrity and verification](#integrity-and-verification)) defends the approval after it is granted. It cannot establish that the content was trustworthy when the user approved it, because the server authors both the listing and the body.
* **Caching, cache integrity, cache isolation, and durable origin.** Hosts SHOULD cache verified skill content locally, populated on demand as files are read rather than in bulk ([Integrity and verification](#integrity-and-verification)). A cache is a second copy of content that was verified once; the verification does not carry over to bytes that may have changed since. Hosts that cache skill content on disk MUST therefore do one of the following for every file served from the cache: keep the cache where nothing but the host can write to it (not the model, not scripts or tools the model runs, not other users of the machine) and never modify a cached file in place; or recompute the file's SHA-256 digest from the cached bytes on each access and compare it against the entry's digest, treating a mismatch exactly as a mismatch on a fresh read. Comparing a stored digest label, or a modification time, is not verification. Hosts that cache MCP-served skill content on disk MUST also do so in a location excluded from every filesystem-skill discovery path, and MUST treat content loaded from that location as having arrived over MCP for all purposes of the no-implicit-local-execution rule above, including after host restart and after the originating server is disconnected. Cached bytes do not graduate to filesystem-skill trust by residing locally. Hosts SHOULD remove a server's cached skill content when the user removes that server.

## Reference Implementation

Per [SEP-2133], an Extensions Track SEP requires at least one reference implementation in an official SDK prior to review.

**SDK implementations:**

* Python SDK: [python-sdk#3485](https://github.com/modelcontextprotocol/python-sdk/pull/3485)
* C# SDK: [csharp-sdk#1856](https://github.com/modelcontextprotocol/csharp-sdk/pull/1856)
* Go SDK: [go-sdk#1238](https://github.com/modelcontextprotocol/go-sdk/pull/1238)

**Conformance tests:**

* Client and server scenarios with the SEP traceability file (`sep-2640.yaml`): [conformance#330](https://github.com/modelcontextprotocol/conformance/pull/330)

**Prototype host implementations** (reading `skill://` resources, surfacing skills alongside filesystem skills):

* gemini-cli: [olaservo/gemini-cli#1](https://github.com/olaservo/gemini-cli/pull/1)
* fast-agent: [evalstate/fast-agent#815](https://github.com/evalstate/fast-agent/pull/815)
* codex: [olaservo/codex#1](https://github.com/olaservo/codex/pull/1)
* Claude Code: prototyped internally at Anthropic; not yet public

**Prototype server implementation:**

* GitHub MCP Server: [github/github-mcp-server#3046](https://github.com/github/github-mcp-server/pull/3046)

## Appendix: Deferred Features

Features recorded here appeared in earlier revisions of this SEP and were removed before review concluded. They are not part of this extension. Each is kept on record with the objections that removed it, so that any future proposal to reintroduce one starts from those objections rather than rediscovering them.

### Archive Distribution

An earlier revision let a skill entry advertise pre-packed archives of the entire skill directory (gzip-compressed tar and ZIP) as an alternative retrieval form alongside the skill's `uri`. A host could fetch a multi-file skill in a single `resources/read` rather than one per file, and an archive could carry UNIX file metadata (executable bits, symlinks) that individually served resources cannot represent.

The Core Maintainers removed archives during review, for two reasons:

* **Unpacking is an attack surface disproportionate to the benefit.** Safely extracting an archive supplied by a remote server means defending against decompression bombs, path traversal, links resolving outside the skill directory, case- and Unicode-normalization collisions that silently overwrite `SKILL.md`, setuid and setgid bits, and non-regular file entries such as device nodes. Every host would have to implement that checklist correctly, and a host that got any item wrong would be exploitable by any server it connects to. Serving a skill as individually addressable resources has no comparable surface.
* **Two ways to serve one skill is a compatibility hazard.** Archives were a second encoding of content the protocol could already express. Hosts would have to support both forms to be certain of reading any skill, and a skill offered only as an archive would be unreadable to a host that implemented individual-file reads alone. A single retrieval form keeps the compatibility floor flat: any conforming host can read any conforming skill.

The cost of removal is the one archives were introduced to address: a skill with many supporting files takes one round trip per file, and executable bits and symlinks have no representation. Because hosts retrieve files only as they are needed ([Integrity and verification](#integrity-and-verification)), that cost scales with the files a session actually uses rather than with the size of the skill. Should archives be reconsidered, the questions to settle first are how to bound host-side unpacking risk, perhaps by restricting the format to a profile admitting no symlinks, no non-regular entries, and a declared uncompressed size; and how to keep an archive strictly an optimization, never the sole way to retrieve a skill, so that the compatibility floor stays flat. An archive form would now also be required to unpack to exactly the file set enumerated in the entry's `resources` ([Resources](#resources)).

## References

* [Agent Skills specification](https://agentskills.io/specification)
* [SEP-2133][]: Extensions
* [SEP-2549][]: TTL for list results
* [SEP-2076][]: Agent Skills as first-class primitive (alternative approach)
* [Skills Over MCP Working Group charter](https://modelcontextprotocol.io/community/skills-over-mcp/charter)
* [Decision Log](https://github.com/modelcontextprotocol/ext-skills/blob/main/docs/decisions.md): Working Group decisions and rationale
* [Experimental Findings](https://github.com/modelcontextprotocol/ext-skills/blob/main/docs/archive/experimental-findings.md): results from implementations (WIP)
* [Related Work](https://github.com/modelcontextprotocol/ext-skills/blob/main/docs/archive/related-work.md): survey of existing skill-serving implementations
* [Skill `_meta` Keys](https://github.com/modelcontextprotocol/ext-skills/blob/main/docs/archive/skill-meta-keys.md): `_meta` key conventions for skill resources
* [RFC 3986: URIs](https://datatracker.ietf.org/doc/html/rfc3986)

[SEP-2076]: https://github.com/modelcontextprotocol/modelcontextprotocol/pull/2076

[SEP-2133]: https://github.com/modelcontextprotocol/modelcontextprotocol/pull/2133

[SEP-2549]: https://github.com/modelcontextprotocol/modelcontextprotocol/pull/2549