# SEP-2663: Tasks Extension
Source: https://modelcontextprotocol.io/seps/2663-tasks-extension

Tasks Extension

Final

Extensions Track

> [!NOTE]
>
> This SEP has reached Final status and is preserved as a historical record of
> the design as accepted. Changes made to the protocol after finalization are
> not reflected here. Refer to the [current
> specification](/specification/latest) and its changelog for authoritative
> requirements.

| Field | Value |
| - | - |
| **SEP** | 2663 |
| **Title** | Tasks Extension |
| **Status** | Final |
| **Type** | Extensions Track |
| **Created** | 2026-04-27 |
| **Author(s)** | Luca Chang ([@LucaButBoring](https://github.com/LucaButBoring)), Caitie McCaffrey ([@CaitieM20](https://github.com/CaitieM20)); on behalf of the Agents Working Group |
| **Sponsor** | Caitie McCaffrey ([@CaitieM20](https://github.com/CaitieM20)) |
| **PR** | [#2663](https://github.com/modelcontextprotocol/modelcontextprotocol/pull/2663) |

***

## Abstract

This SEP defines an extension that allows a server to respond to a `tools/call` request with an asynchronous *task handle* instead of a final result, allowing the client to retrieve the eventual result by polling. The extension introduces three methods: `tasks/get`, `tasks/update`, and `tasks/cancel`; a polymorphic-result discriminator (`resultType: "task"`); and a `Task` shape that carries a task status, in-progress server-to-client requests, and a final result or error. Task creation is server-directed: the client signals support by including the extension in its per-request capabilities, and the server decides on a per-request basis whether to materialize a task.

Tasks will become a foundational building block of MCP and are expected to be supported in future protocol versions. The experimental `tasks` feature in the `2025-11-25` specification served as a stopgap until the protocol's extension mechanism was available. Now that [extensions](https://modelcontextprotocol.io/extensions/overview) have been [formalized](./2133-extensions.md), moving tasks to an official extension gives the feature time to incubate and evolve based on additional real-world implementation feedback, without being constrained by the core specification's release cadence. Once the extension has stabilized and achieved broad adoption, it is intended to be promoted into the core protocol.

This proposal *removes* the version of [tasks](https://modelcontextprotocol.io/specification/2025-11-25/basic/utilities/tasks) specified in the `2025-11-25` release from the core protocol and moves it to an Extension. It also proposes updates to Tasks shaped by implementation feedback since that release, and by several changes to the base protocol included in the `2026-06-30` specification:

* [SEP-2260: Require Server requests to be associated with a Client request](./2260-Require-Server-requests-to-be-associated-with-Client-requests.md)
* [SEP-2322: Multi Round-Trip Requests](./2322-MRTR.md)
* [SEP-2243: HTTP Header Standardization for Streamable HTTP Transport](./2243-http-standardization.md)
* [SEP-2567: Sessionless MCP via Explicit State Handles](./2567-sessionless-mcp.md)
* [SEP-2575: Make MCP Stateless](https://github.com/modelcontextprotocol/modelcontextprotocol/pull/2575)

## Motivation

The experimental [tasks](https://modelcontextprotocol.io/specification/2025-11-25/basic/utilities/tasks) feature served as an alternate execution mode for tool calls, elicitation, and sampling, allowing receivers to return a poll handle instead of blocking until a final result was ready. Implementation experience surfaced several challenges:

1. **The handshake is fragile.** Tasks today expose method-level capabilities (`tasks.requests.tools.call` declares that `tools/call` **MAY** be task-augmented) alongside a tool-level `execution.taskSupport` field that declares whether a particular tool will accept the augmentation. Clients express their own support for tasks by passing a `task` parameter on their requests, but **MUST NOT** include it if the method/tool does not support tasks. A client that wants to opt into tasks must therefore prime its state with a `tools/list` call before issuing any task-augmented request, and cannot blindly attach a `task` parameter to every request to handle tools isomorphically. This is confusing, implicit, and easy to get wrong.

2. **`tasks/result` is a blocking trap.** In the current flow, a client that observes `input_required` is required to call `tasks/result` prematurely so that the server has an SSE stream on which to side-channel elicitation or sampling requests. `tasks/result` then blocks until the entire operation completes. This forces long-lived persistent connections that many clients and servers do not want to implement, and it conflicts with [SEP-2260](./2260-Require-Server-requests-to-be-associated-with-Client-requests.md), which disallows unsolicited server-to-client requests outright. Under SEP-2260, the SSE semantics that justified the blocking behavior no longer apply.

3. **`tasks/list` scoping cannot be defined.** To avoid clients cancelling or retrieving results for tasks they shouldn't have access to, all tasks should be bound to some sort of "authorization context," the implementation of which is left to individual servers according to their existing bespoke permission models. However, in many cases, it is not possible to perform this binding, in which case the task ID becomes the only line of defense against contamination. In this scenario, it is unsafe for a server to support `tasks/list` at all. While it was possible for tasks to instead be bound to a session, [SEP-2567](https://github.com/modelcontextprotocol/modelcontextprotocol/pull/2567) removes sessions from the protocol. There is no other natural scope a server can define unilaterally — task IDs can be unguessable handles that a server can recognize one at a time, but servers cannot reliably correlate two unrelated handles to the same caller without additional state.

Beyond implementation challenges, tasks face another structural issue: **Client-hosted tasks are no longer expressible.** [SEP-1686](./1686-tasks.md) permitted clients to host tasks for elicitation and sampling, in part to avoid coupling tasks to tool calls. [SEP-2260](./2260-Require-Server-requests-to-be-associated-with-Client-requests.md) makes any unsolicited server-to-client request invalid; every server-to-client polling request under client-hosted tasks would be unsolicited by definition.

This proposal intends to solve the above issues by redesigning certain aspects of the feature and moving tasks out to an official extension. Redefining tasks as an official extension gives the feature more time to incubate and evolve independently of the core specification, promoting adoption. As part of the redesign, this proposal consolidates the polling lifecycle into `tasks/get` and a new `tasks/update` to remove the blocking `tasks/result` method. The redesign allows servers to return tasks unsolicited (in response to ordinary, non-`task`-flagged requests) to eliminate the per-request opt-in and the `tools/list` warmup, relying instead on the extension capability as the single handshake point. Finally, this proposal removes client-hosted elicitation and sampling tasks in compliance with [SEP-2260](./2260-Require-Server-requests-to-be-associated-with-Client-requests.md).

## Specification

The MCP Tasks extension allows certain requests to be augmented with **tasks**. Tasks are durable state machines that carry information about the underlying execution state of the request they augment, and are intended for client polling and deferred result retrieval. Each task is uniquely identifiable by a server-generated **task ID**.

Tasks are useful for representing expensive computations and batch processing requests, and map naturally onto external job APIs.

### Extension Identifier

This extension is identified as: `io.modelcontextprotocol/tasks`.

### Capability Negotiation

The client and server declare support for the tasks extension in their respective capabilities objects (using updated form from [SEP-2575: Make MCP Stateless](https://github.com/modelcontextprotocol/modelcontextprotocol/pull/2575)):

```jsonc theme={null}
// Client to server, in per-request capabilities
{
  // Other request parameters...
  "params": {
    "_meta": {
      "io.modelcontextprotocol/clientCapabilities": {
        "extensions": {
          "io.modelcontextprotocol/tasks": {},
        },
      },
    },
  },
}
```

```jsonc theme={null}
// Server to client, in response to server/discover
{
  "result": {
    // Other response parameters...
    "capabilities": {
      "extensions": {
        "io.modelcontextprotocol/tasks": {},
      },
    },
  },
}
```

No extension-specific settings are currently defined; an empty object indicates support.

A server that has negotiated this extension **MAY** return `CreateTaskResult` in lieu of a standard result (e.g. `CallToolResult`) in response to any supported request at its own discretion and on a per-request basis. The server is the sole decider; clients do not signal task preference on the request itself. The client declaring the extension capability does not suggest that it requires a `CreateTaskResult` in response to that request.

A server **MUST NOT** return `CreateTaskResult` to a client that did not include the extension capability on its request, regardless of prior declarations. A client that has negotiated this extension **MUST** be prepared to handle either `CallToolResult` or `CreateTaskResult` in response to any supported request it issues. A client that receives `CreateTaskResult` in response to an unsupported request type **MUST** interpret this as an invalid response to the request.

If a server is unable to service a request to a client that does not declare this extension capability without returning `CreateTaskResult`, the server **MUST** return an error with the code `-32021` (Missing Required Client Capability), indicating the required extension in the error response:

```jsonl theme={null}
{
  "jsonrpc": "2.0",
  "id": 1,
  "error": {
    // MISSING_REQUIRED_CLIENT_CAPABILITY
    "code": -32021,
    // Message provided for example purposes only. The content of this example message is non-normative.
    "message": "Missing required client capability",
    "data": {
      "requiredCapabilities": {
        "extensions": {
          "io.modelcontextprotocol/tasks": {}
        }
      }
    }
  }
}
```

### Supported Methods

The following methods currently support task-augmented execution:

* `tools/call`

This specification may be extended to support tasks over other request types in the future; implementations **SHOULD** be designed to accommodate additional request types in future revisions of this specification.

### Polymorphic Results

A request that is eligible for task-augmentation may return one of two distinct result shapes — the request's standard result, or a `CreateTaskResult`. The discriminator is the `resultType` field on the result object, introduced by [SEP-2322](./2322-MRTR.md):

```typescript theme={null}
// "task" is introduced by this extension.
type ResultType = "complete" | "input_required" | "task" | string;
```

Servers **MUST** set `resultType` to `"task"` when returning a `CreateTaskResult` so that clients can distinguish it from a standard result. Servers **MUST NOT** set `resultType` to `"task"` on result types other than `CreateTaskResult`.

Client implementors are advised that existing code returning a fixed shape (e.g., a `tools/call` method returning `CallToolResult`) need not change their public contract — they can transparently drive the polling flow internally and surface only the final, completed result. New implementation surfaces **MAY** expose the task lifecycle directly for applications able to leverage it.

### Tasks

A `Task` carries operational metadata about ongoing work.

```typescript theme={null}
interface Task {
  /** Stable identifier for this task. */
  taskId: string;

  /** Current task status. */
  status: "working" | "input_required" | "completed" | "cancelled" | "failed";

  /**
   * Optional message describing the current task state.
   * This can provide context for any status, for example (non-normative):
   * - Progress descriptions for "working"
   * - Work blocked on "input_required"
   * - Reasons for "cancelled" status
   * - Summaries for "completed" status
   * - Additional information for "failed" status (e.g., error details, what went wrong)
   *
   * This MAY be exposed to the end-user or model.
   */
  statusMessage?: string;

  /** ISO 8601 timestamp when the task was created. */
  createdAt: string;

  /** ISO 8601 timestamp when the task was last updated. */
  lastUpdatedAt: string;

  /**
   * Time-to-live duration from creation in integer milliseconds, null for unlimited.
   * The server may discard the task after the TTL elapses. This value MAY change
   * over the lifetime of a task.
   */
  ttlMs: number | null;

  /**
   * Suggested polling interval in integer milliseconds. Clients SHOULD honor
   * this value to avoid overwhelming the server. This value MAY change over
   * the lifetime of a task.
   */
  pollIntervalMs?: number;
}
```

#### Task Status

Tasks can be in one of the following states:

* `working`: The request is currently being processed.
* `input_required`: The server needs input from the client before the task can proceed. The `tasks/get` response will include outstanding requests in the `inputRequests` field. The client **MUST** inspect this field and **SHOULD** provide responses via the `inputResponses` field in subsequent `tasks/update` requests.
* `completed`: The request completed successfully and results are available in the `result` field. This includes tool calls that returned results with `isError: true`.
* `failed`: The request failed due to a JSON-RPC error during execution. The task will include the `error` field with the JSON-RPC error details. This status **MUST NOT** be used for non-JSON-RPC errors.
* `cancelled`: The request was cancelled before completion.

Derived shapes of `Task` inline status-specific payload fields and are used by `tasks/get` responses and `notifications/tasks` notifications:

```ts theme={null}
/**
 * A task that is in a normal working state.
 * Used by tasks/get and notifications/tasks.
 */
export interface WorkingTask extends Task {
  status: "working";
}

/**
 * A task that is waiting for input from the client.
 * Used by tasks/get and notifications/tasks.
 */
export interface InputRequiredTask extends Task {
  status: "input_required";
  /**
   * Server-to-client requests that need to be fulfilled during task execution.
   * Keys are arbitrary identifiers for matching requests to responses.
   */
  inputRequests: InputRequests;
}

/**
 * A task that has completed successfully.
 * Used by tasks/get and notifications/tasks.
 */
export interface CompletedTask extends Task {
  status: "completed";
  /**
   * The final result of the task.
   * The structure matches the result type of the original request.
   * For example, a CallToolRequest task would return the CallToolResult structure.
   */
  result: JSONObject;
}

/**
 * A task that has failed due to a JSON-RPC error.
 * Used by tasks/get and notifications/tasks.
 */
export interface FailedTask extends Task {
  status: "failed";
  /**
   * The JSON-RPC error that caused the task to fail.
   */
  error: JSONObject;
}

/**
 * A task that has been cancelled.
 * Used by tasks/get and notifications/tasks.
 */
export interface CancelledTask extends Task {
  status: "cancelled";
}

/**
 * A union type representing a task with optional inlined result/error/inputRequests fields.
 * This type is used by tasks/get and notifications/tasks to provide complete task state
 * including terminal results or pending input requests.
 */
export type DetailedTask =
  WorkingTask | InputRequiredTask | CompletedTask | FailedTask | CancelledTask;
```

### Task Creation

A server returns `CreateTaskResult` in lieu of the standard result shape for a request to indicate that request will be processed asynchronously.

```typescript theme={null}
// resultType: "task"
type CreateTaskResult = Result & Task;
```

**Example Request (CallToolRequest):**

```json theme={null}
{
  "jsonrpc": "2.0",
  "id": 1,
  "method": "tools/call",
  "params": {
    "name": "get_weather",
    "arguments": {
      "city": "New York"
    }
  }
}
```

**Example Response (CreateTaskResult):**

```json theme={null}
{
  "jsonrpc": "2.0",
  "id": 1,
  "result": {
    "resultType": "task",
    "taskId": "786512e2-9e0d-44bd-8f29-789f320fe840",
    "status": "working",
    "statusMessage": "The operation is now in progress.",
    "createdAt": "2025-11-25T10:30:00Z",
    "lastUpdatedAt": "2025-11-25T10:40:00Z",
    "ttlMs": 60000,
    "pollIntervalMs": 5000
  }
}
```

The embedded `task` is the seed state for the task, typically (though not necessarily) with `status: "working"`. The client uses `task.taskId` for all subsequent `tasks/get`, `tasks/update`, and `tasks/cancel` calls.

A server **MUST NOT** return `CreateTaskResult` until the task is durably created — that is, until a `tasks/get` for the returned `taskId` would resolve. In eventually-consistent environments, the server **MUST** wait for consistency before responding. This requirement eliminates the need for clients to speculatively poll for task creation.

Server implementations that use multi round-trip requests in conjunction with task creation (for example, a tool that requires elicitation over `InputRequiredResult` before creating a task) **SHOULD** resolve all MRTR exchanges *synchronously* before responding with a `CreateTaskResult`.

### Task Polling

Clients poll for task completion by sending `tasks/get` requests.

Clients **SHOULD** respect the `pollIntervalMs` provided in responses when determining polling frequency. The `pollIntervalMs` **MAY** change over the lifetime of a task. Servers **MAY** rate-limit clients polling more frequently than the recorded `pollIntervalMs`.

Clients **SHOULD** continue polling until the task reaches a terminal status or until invoking `tasks/cancel`. Clients **SHOULD** persist task IDs to durable storage so that polling can resume after a crash or restart.

#### Request

```typescript theme={null}
interface GetTaskRequest extends JSONRPCRequest {
  method: "tasks/get";
  params: {
    /** Identifier of the task to query. */
    taskId: string;
  };
}
```

#### Response

Upon receiving a `tasks/get` request, the server **MUST** check the status of the task and respond accordingly:

1. If the status is `working`, the server **MUST** return a a `Task` object with status `working`.
2. If the status is `input_required`, the server **MUST** return a `Task` object with status `input_required` and an `inputRequests` field defined in [Multi Round-Trip Requests](./2322-MRTR.md). The `inputRequests` field **MUST** contain all outstanding requests from the server to the client that need to be fulfilled before the task can proceed.
3. If the status is `completed`, the server **MUST** return a `Task` object with status `completed` and a `result` field containing the final result of the task.
4. If the status is `cancelled`, the server **MUST** return a `Task` object with status `cancelled`.
5. If the status is `failed`, the server **MUST** return a `Task` object with status `failed` and the error that occurred during execution.

```typescript theme={null}
type GetTaskResult = Result & DetailedTask;
```

The response carries the appropriate response variant for the task's current status (see [Task Status](#task-status)). The `resultType` field **MUST** be set to `"complete"` on this object as it is the standard result shape for the `tasks/get` request.

If the task has a non-null `ttlMs`, clients **MAY** treat the TTL as a backstop: if the task's observable status has not reflected the update after `createdAt` plus `ttlMs` has elapsed, the client **MAY** consider the task to no longer be usable. Conversely, servers **MAY** mark a task as `failed` at any point after the TTL elapses, and subsequently delete it at any time. The value of `ttlMs` **MAY** change over the lifetime of a task.

### Task Update Requests

When a task requires input from the client (indicated by the `input_required` status), the server includes outstanding requests in the `inputRequests` field of the `tasks/get` response (see [Multi Round-Trip Requests](./2322-MRTR.md)). The client provides responses via the `inputResponses` field in one or more subsequent `tasks/update` requests.

When a client observes a `tasks/get` response (or `notifications/tasks` notification) with `status: "input_required"`, the client **SHOULD** fulfill the outstanding requests in `inputRequests` by sending one or more `tasks/update` requests with corresponding `inputResponses`. After sending a `tasks/update`, the client **SHOULD** continue observing the task's status via polling (`tasks/get`) or notifications (`notifications/tasks`) until it reaches a terminal state.

Clients **MUST** treat each entry in `inputRequests` as they would the equivalent standalone server-to-client request — for example, an elicitation request surfaced via `inputRequests` is subject to the same trust model and user-facing behavior as a direct `elicitation/create` request. Clients **SHOULD** deduplicate `inputRequests` keys across consecutive polls to avoid presenting the same request to the user or model more than once.

Each request key in `inputRequests` **MUST** be unique over the lifetime of a single task. A server **MUST NOT** reuse a key for a subsequent server-to-client request after a response for that key has been delivered, and **MUST NOT** use the same key to refer to two distinct requests over a task's lifetime. This guarantees that `inputResponses` keyed by the same identifier always refer to the request the client expects, eliminates ambiguity for clients deduplicating across polls, and lets servers ignore `inputResponses` for unknown or already-satisfied requests.

#### Request

```typescript theme={null}
interface UpdateTaskRequest extends JSONRPCRequest {
  method: "tasks/update";
  params: {
    /** Identifier of the task to update. */
    taskId: string;

    /**
     * Responses to outstanding inputRequests previously surfaced by the
     * server. Shape per MRTR. Each key MUST correspond to a currently-
     * outstanding inputRequest key.
     */
    inputResponses: InputResponses;
  };
}
```

#### Response

```typescript theme={null}
type UpdateTaskResult = Result; // empty acknowledgement
```

On success, the server **MUST** acknowledge the request with an empty result. The acknowledgement is *eventually consistent*: the server **MAY** accept the responses and return the ack before the task's observable status (via `tasks/get` or `notifications/tasks`) reflects them. Servers **SHOULD** return a JSON-RPC error if the `taskId` does not correspond to a known task. Clients **SHOULD** track `inputRequests` keys to avoid responding to requests more than once.

A server **SHOULD** ignore any `inputResponses` responses mapped to a key that is not currently outstanding for the task — including keys that were never issued, keys that have already been answered, and keys whose corresponding request has been superseded. A server **MAY** accept a partial set of responses (a strict subset of currently-outstanding keys);

The `resultType` field **MUST** be set to `"complete"` on `UpdateTaskResult` as it is the standard result shape for the `tasks/update` request.

### Task Cancellation

A client sends a `tasks/cancel` request to signal its intent to cancel an in-progress task. The `notifications/cancelled` notification **MUST NOT** be used for task cancellation.

#### Request

```typescript theme={null}
interface CancelTaskRequest extends JSONRPCRequest {
  method: "tasks/cancel";
  params: {
    taskId: string;
  };
}
```

#### Response

```typescript theme={null}
type CancelTaskResult = Result; // empty acknowledgement
```

The server **MUST** acknowledge the request with an empty result. Servers **SHOULD** return a JSON-RPC error if the `taskId` does not correspond to a known task. Cancellation processing is *eventually consistent* — the task's observable status **MAY** remain `working` (or some other non-terminal status) after the ack, and **MAY** ultimately reach a terminal status other than `cancelled` if the work finished before cancellation could take effect.

Cancellation is **cooperative**: The request signals intent, and the server decides whether and when to honor it. A server is not obligated to actually stop the work; it is only obligated to acknowledge the request. Eventual transition to `cancelled` is not guaranteed.

Clients **MAY** delete all state associated with the task as soon as they send a cancellation (e.g., it no longer needs to retain the list of `inputRequests` keys that it has already responded to). The client does not need to poll `tasks/get` again to wait for the task to reach the `cancelled` state.

The `resultType` field **MUST** be set to `"complete"` on `CancelTaskResult` as it is the standard result shape for the `tasks/cancel` request.

### Task Status Notifications

Servers **MAY** push status updates via `notifications/tasks` notifications in addition to servicing client polls:

```typescript theme={null}
export type TaskStatusNotificationParams = NotificationParams & Task;

export interface TaskStatusNotification extends JSONRPCNotification {
  method: "notifications/tasks";
  params: TaskStatusNotificationParams;
}
```

To begin listening for task status notifications, clients send a `subscriptions/listen` request to the server including a list of task IDs the client is interested in (see [SEP-2575](https://github.com/modelcontextprotocol/modelcontextprotocol/pull/2575)):

```typescript theme={null}
export interface SubscriptionsListenRequest extends Request {
  method: "subscriptions/listen";
  params: {
    // Other existing fields...
    notifications: {
      taskIds?: string[];
      // Other existing fields...
    };
  };
}
```

In its acknowledgement notification, the server includes the list of task IDs it has agreed to send task status notifications for, if any:

```typescript theme={null}
export interface SubscriptionsAcknowledgedNotification extends Notification {
  method: "notifications/subscriptions/acknowledged";
  params: {
    notifications: {
      /**
       * Subscribe to notifications/tasks for specific task IDs.
       */
      taskIds?: string[];
      // Other existing fields...
    };
  };
}
```

If a client requests task status notifications but does not declare the `io.modelcontextprotocol/tasks` extension capability, the server **MUST** return a JSON-RPC error specifying the missing capabilities:

```jsonl theme={null}
{
  "jsonrpc": "2.0",
  "id": 12,
  "error": {
    // MISSING_REQUIRED_CLIENT_CAPABILITY
    "code": -32021,
    // Message provided for example purposes only. The content of this example message is non-normative.
    "message": "Missing required client capability",
    "data": {
      "requiredCapabilities": {
        "extensions": {
          "io.modelcontextprotocol/tasks": {}
        }
      }
    }
  }
}
```

Each notification carries a complete `DetailedTask` for the current status, identical to what `tasks/get` would have returned at that moment.

**Notification:**

```json theme={null}
{
  "jsonrpc": "2.0",
  "method": "notifications/tasks",
  "params": {
    "taskId": "786512e2-9e0d-44bd-8f29-789f320fe840",
    "status": "completed",
    "createdAt": "2025-11-25T10:30:00Z",
    "lastUpdatedAt": "2025-11-25T10:50:00Z",
    "ttlMs": 60000,
    "pollIntervalMs": 5000,
    "result": {
      "content": [
        {
          "type": "text",
          "text": "Operation completed successfully."
        }
      ],
      "isError": false
    }
  }
}
```

The notification includes the full task object, allowing clients to access the complete task state and final results without polling the `tasks/get` method. Clients **MAY** continue polling `tasks/get` in addition to subscribing to task status notifications, but need not do so.

`notifications/progress` and `notifications/message` notifications **MUST NOT** be sent on the `subscriptions/listen` stream for a task, and are not supported on tasks in general in this specification.

### Streamable HTTP: Routing Headers

When `tasks/get`, `tasks/update`, or `tasks/cancel` is sent over the Streamable HTTP transport, the client **MUST** set the `Mcp-Name` header (defined by [SEP-2243](./2243-http-standardization.md)) to the value of `params.taskId`. This allows transport intermediaries and load balancers to route subsequent requests for the same task to the server instance holding its state, which is typically required for correctness. The `Mcp-Method` header is set to the JSON-RPC method name per [SEP-2243](./2243-http-standardization.md).

### Example Message Flow

Consider a simple tool call, `hello_world`, requiring an elicitation for the user to provide their name. The tool itself takes no arguments.

To invoke this tool, the client makes a `CallToolRequest` as follows:

```jsonc theme={null}
{
  "jsonrpc": "2.0",
  "id": 2,
  "method": "tools/call",
  "params": {
    "name": "hello_world",
    "arguments": {},
    "_meta": {
      // Other metadata...
      "io.modelcontextprotocol/clientCapabilities": {
        "extensions": {
          "io.modelcontextprotocol/tasks": {},
        },
      },
    },
  },
}
```

The server determines (via bespoke logic) that it wants to create a task to represent this work, and it immediately returns a `CreateTaskResult`:

```json theme={null}
{
  "jsonrpc": "2.0",
  "id": 2,
  "result": {
    "resultType": "task",
    "taskId": "786512e2-9e0d-44bd-8f29-789f320fe840",
    "status": "working",
    "createdAt": "2025-11-25T10:30:00Z",
    "lastUpdatedAt": "2025-11-25T10:50:00Z",
    "ttlMs": 3600000,
    "pollIntervalMs": 5000
  }
}
```

Once the client receives the `CreateTaskResult`, it begins polling `tasks/get`:

```json theme={null}
{
  "jsonrpc": "2.0",
  "id": 3,
  "method": "tasks/get",
  "params": {
    "taskId": "786512e2-9e0d-44bd-8f29-789f320fe840"
  }
}
```

On each request while the task is in a `"working"` status, the server returns a regular task response:

```json theme={null}
{
  "jsonrpc": "2.0",
  "id": 3,
  "result": {
    "resultType": "complete",
    "taskId": "786512e2-9e0d-44bd-8f29-789f320fe840",
    "status": "working",
    "createdAt": "2025-11-25T10:30:00Z",
    "lastUpdatedAt": "2025-11-25T10:50:00Z",
    "ttlMs": 3600000,
    "pollIntervalMs": 5000
  }
}
```

Eventually, the server reaches the point at which it needs to send an elicitation to the user. It sets the task status to `"input_required"` to signal this. On the next `tasks/get` request from the client, the server sends the elicitation payload via the `inputRequests` field. Note that while task `inputRequests` share structural similarities with [SEP-2322](./2322-MRTR.md) multi round-trip requests, they are a distinct mechanism: task `inputRequests` are surfaced via `tasks/get` and fulfilled via `tasks/update`, not via retries of the original method. A server that needs client input *before* returning a `CreateTaskResult` (e.g. to decide whether to proceed) uses the multi round-trip request flow on the original request; a server that needs client input *during* task execution uses the `inputRequests`/`inputResponses` mechanism described here.

```json theme={null}
{
  "jsonrpc": "2.0",
  "id": 4,
  "method": "tasks/get",
  "params": {
    "taskId": "786512e2-9e0d-44bd-8f29-789f320fe840"
  }
}
```

```json theme={null}
{
  "id": 4,
  "jsonrpc": "2.0",
  "result": {
    "resultType": "complete",
    "taskId": "786512e2-9e0d-44bd-8f29-789f320fe840",
    "status": "input_required",
    "createdAt": "2025-11-25T10:30:00Z",
    "lastUpdatedAt": "2025-11-25T10:50:00Z",
    "ttlMs": 3600000,
    "pollIntervalMs": 5000,
    "inputRequests": {
      "name": {
        "method": "elicitation/create",
        "params": {
          "mode": "form",
          "message": "Please enter your name.",
          "requestedSchema": {
            "type": "object",
            "properties": {
              "name": { "type": "string" }
            },
            "required": ["name"]
          }
        }
      }
    }
  }
}
```

For thoroughness, let's consider a case where the client happens to poll `tasks/get` again *before* the user has fulfilled the elicitation request. As `inputRequests` is effectively a point-in-time snapshot of all outstanding server-to-client requests associated with the task, the server includes the same request again, despite the client having already seen this information (the client is advised to deduplicate `inputRequests` with the same key for UX purposes):

```json theme={null}
{
  "jsonrpc": "2.0",
  "id": 5,
  "method": "tasks/get",
  "params": {
    "taskId": "786512e2-9e0d-44bd-8f29-789f320fe840"
  }
}
```

```json theme={null}
{
  "id": 5,
  "jsonrpc": "2.0",
  "result": {
    "resultType": "complete",
    "taskId": "786512e2-9e0d-44bd-8f29-789f320fe840",
    "status": "input_required",
    "createdAt": "2025-11-25T10:30:00Z",
    "lastUpdatedAt": "2025-11-25T10:50:00Z",
    "ttlMs": 3600000,
    "pollIntervalMs": 5000,
    "inputRequests": {
      "name": {
        "method": "elicitation/create",
        "params": {
          "mode": "form",
          "message": "Please enter your name.",
          "requestedSchema": {
            "type": "object",
            "properties": {
              "name": { "type": "string" }
            },
            "required": ["name"]
          }
        }
      }
    }
  }
}
```

The user enters their name, and the client makes a `tasks/update` request with the satisfied information:

```json theme={null}
{
  "jsonrpc": "2.0",
  "id": 6,
  "method": "tasks/update",
  "params": {
    "taskId": "786512e2-9e0d-44bd-8f29-789f320fe840",
    "inputResponses": {
      "name": {
        "action": "accept",
        "content": {
          "input": "Luca"
        }
      }
    }
  }
}
```

The server acknowledges the request:

```json theme={null}
{
  "jsonrpc": "2.0",
  "id": 6,
  "result": {
    "resultType": "complete"
  }
}
```

Asynchronously, the server processes it and moves the task back into the `working` status:

```json theme={null}
{
  "jsonrpc": "2.0",
  "id": 7,
  "method": "tasks/get",
  "params": {
    "taskId": "786512e2-9e0d-44bd-8f29-789f320fe840"
  }
}
```

```json theme={null}
{
  "id": 7,
  "jsonrpc": "2.0",
  "result": {
    "resultType": "complete",
    "taskId": "786512e2-9e0d-44bd-8f29-789f320fe840",
    "status": "working",
    "createdAt": "2025-11-25T10:30:00Z",
    "lastUpdatedAt": "2025-11-25T10:50:00Z",
    "ttlMs": 3600000,
    "pollIntervalMs": 5000
  }
}
```

Eventually, the server completes the request, so it stores the final `CallToolResult` and moves the task into the `"completed"` status. On the next `tasks/get` request, the server sends the final tool result inlined into the task object:

```json theme={null}
{
  "jsonrpc": "2.0",
  "id": 8,
  "method": "tasks/get",
  "params": {
    "taskId": "786512e2-9e0d-44bd-8f29-789f320fe840"
  }
}
```

```json theme={null}
{
  "jsonrpc": "2.0",
  "id": 8,
  "result": {
    "resultType": "complete",
    "taskId": "786512e2-9e0d-44bd-8f29-789f320fe840",
    "status": "completed",
    "createdAt": "2025-11-25T10:30:00Z",
    "lastUpdatedAt": "2025-11-25T10:50:00Z",
    "ttlMs": 3600000,
    "pollIntervalMs": 5000,
    "result": {
      "content": [
        {
          "type": "text",
          "text": "Hello, Luca!"
        }
      ],
      "isError": false
    }
  }
}
```

### Error Handling

Tasks use two error reporting mechanisms:

1. **Protocol Errors**: Standard JSON-RPC errors for protocol-level issues
2. **Task Execution Errors**: Errors in the underlying request execution, reported through task status

#### Protocol Errors

Servers **MUST** return standard JSON-RPC errors for the following protocol error cases:

* Invalid or nonexistent `taskId`: `-32602` (Invalid params)
  * Servers **MUST** return this error for `tasks/get`.
  * Servers **SHOULD** return this error for `tasks/update` and `tasks/cancel`.
* Internal errors: `-32603` (Internal error)
* Missing required client capabilities: `-32021` (Missing Required Client Capability)
  * Servers **MUST** return this error for non-declaring clients requesting task notifications on `subscriptions/listen`.
  * Servers **MUST** return this error for non-declaring clients issuing `tasks/get`, `tasks/update`, and `tasks/cancel` requests.

Servers **SHOULD** provide informative error messages to describe the cause of errors.

**Example: Task not found**

```json theme={null}
{
  "jsonrpc": "2.0",
  "id": 70,
  "error": {
    "code": -32602,
    "message": "Failed to retrieve task: Task not found"
  }
}
```

**Example: Task expired**

```json theme={null}
{
  "jsonrpc": "2.0",
  "id": 71,
  "error": {
    "code": -32602,
    "message": "Failed to retrieve task: Task has expired"
  }
}
```

Servers are not required to retain tasks indefinitely. It is compliant behavior for a server to return an error stating the task cannot be found if it has purged an expired task.

#### Task Execution Errors

When the underlying request encounters a JSON-RPC protocol error during execution, the task moves to the `failed` status. The `tasks/get` response **SHOULD** include a `statusMessage` field with diagnostic information about the failure, and **MUST** include the `error` field with the JSON-RPC error.

The `failed` status **MUST NOT** be used to represent non-JSON-RPC errors, such as a tool result that completed with `isError: true`. Errors within the context of a protocol method result **MUST** use the `completed` status with the error details in the `result` field. This maintains a strong separation between protocol-level faults (which use the `failed` status) and other faults.

**Example: Task with JSON-RPC execution error**

```json theme={null}
{
  "jsonrpc": "2.0",
  "id": 4,
  "result": {
    "resultType": "task",
    "taskId": "786512e2-9e0d-44bd-8f29-789f820fe840",
    "status": "failed",
    "createdAt": "2025-11-25T10:30:00Z",
    "lastUpdatedAt": "2025-11-25T10:40:00Z",
    "ttlMs": 3600000,
    "statusMessage": "Tool execution failed: API rate limit exceeded",
    "error": {
      "code": -32603,
      "message": "API rate limit exceeded"
    }
  }
}
```

**Example: Tool call completed with tool error (isError: true)**

For tool calls that complete successfully at the protocol level but return an tool-level error (indicated by `isError: true` in the tool result), the task reaches `completed` status with the tool result in the `result` field:

```json theme={null}
{
  "jsonrpc": "2.0",
  "id": 5,
  "result": {
    "resultType": "task",
    "taskId": "786512e2-9e0d-44bd-8f29-789f820fe840",
    "status": "completed",
    "createdAt": "2025-11-25T10:30:00Z",
    "lastUpdatedAt": "2025-11-25T10:40:00Z",
    "ttlMs": 3600000,
    "result": {
      "content": [
        {
          "type": "text",
          "text": "Failed to process request: invalid input"
        }
      ],
      "isError": true
    }
  }
}
```

The `tasks/get` endpoint returns exactly what the underlying request would have returned:

* If the underlying request resulted in a JSON-RPC error, the task uses `failed` status and the `error` field **MUST** contain that JSON-RPC error.
* If the request completed with a result (even if `isError: true` for tool results), the task uses `completed` status and the `result` field **MUST** contain that result.

### Reservations

* The `tasks/` method prefix and `notifications/tasks/` notification prefix are reserved for this extension.
* The result-discriminator value `"task"` for `resultType` is reserved for this extension.
* The label `io.modelcontextprotocol/tasks` is reserved for this extension.

## Rationale

### Unsolicited Tasks vs. Immediate Results

An [alternative proposal](https://github.com/modelcontextprotocol/modelcontextprotocol/pull/1905) would have handled the immediate result case individually, and with slightly different preconditions: *If* tasks are supported, *and* the client supports immediate task results, *then* servers may return a regular result in response to a task-augmented request. That version of immediate results looked like a better option at the time, as it implied no breaking changes on top of the initial tasks specification.

However, as we look to [move away](https://blog.modelcontextprotocol.io/posts/2025-12-19-mcp-transport-future/) from stateful protocol interactions and given the current experimental state of tasks in general, it seems worth proposing a somewhat more radical change that reduces the complexity of the overall specification and makes tasks more "native" to MCP at this time. In particular, the choice to allow unsolicited tasks (in *addition* to immediate results) means promoting tasks to a first-class concept intended for all persistent operations, as opposed to being a parallel and somewhat specialized concept.

This happens to align with the proposed [SEP-2322](./2322-MRTR.md), but the two are not coupled with one another.

### Splitting Reads (`tasks/get`) and Writes (`tasks/update`)

Earlier drafts of this redesign let `tasks/get` carry `inputResponses` so a single round trip would both submit responses and observe the resulting state. That conflation has costs: it makes the read path non-idempotent (a retried `tasks/get` could re-submit responses), it forces the read path to share the eventual-consistency model of the write, and it complicates intermediaries that want to cache or deduplicate reads. Splitting the methods leaves `tasks/get` as a pure, idempotent read that any layer can cache or replay safely, and confines write semantics — including their eventual-consistency window — to `tasks/update`.

`tasks/update`'s ack-only response shape follows from the same separation: there is no read data the server needs to return that the client cannot get from a follow-up `tasks/get`, and forcing an embedded `Task` into the response would re-introduce the non-idempotency we are trying to avoid. The cost is one extra round-trip per round of input — paid only when the task actually requires a client request.

### Task Creation Consistency

The following new requirement is introduced:

> A server **MUST NOT** return `CreateTaskResult` until the task is durably created — that is, until a `tasks/get` for the returned `taskId` would resolve. In eventually-consistent environments, the server **MUST** wait for consistency before responding. This requirement eliminates the need for clients to speculatively poll for task creation.

Unlike `tasks/update` and `tasks/cancel`, task creation is strongly-consistent. This has to be the case to avoid speculative `tasks/get` requests from requestors that would otherwise not know if a task has silently been dropped or if it simply has not been created yet. Conversely, eventual consistency in `tasks/update` and `tasks/cancel` works because the client behavior is not contingent on the results of those operations (the client can continue to poll either way). While consistent task creation does increase latency costs in distributed systems that did not already behave this way, explicitly introducing this requirement simplifies client implementations and eliminates a source of undefined behavior.

This also aligns with long-running operation APIs in general, which typically require that once an operation is acknowledged, it must be findable via the polling endpoint.

### Ack-only Cancellation

In the `2025-11-25` design of tasks, `tasks/cancel` returned a task describing the task's state immediately after the cancellation attempt. That return shape implies a synchronous read — the server must consult task state to populate it — but cancellation is inherently asynchronous in many applications (a separate worker decides whether and when to honor it), so the returned task object would in many cases simply repeat what the next `tasks/get` would show. Reducing `tasks/cancel` to an ack matches the operation's actual semantics: The request is a signal, not a state query. Clients that want to know the post-cancel status do so via `tasks/get` on the same code path they use for all other state observation.

The eventual-consistency on the ack is the same separation as for `tasks/update`: The server may record the cancellation request and respond before the worker has actually transitioned the task, without allowing the client to interpret the ack as strongly-consistent.

While `tasks/update` and `tasks/cancel` use ack-only response shapes for the reasons above, servers **SHOULD** still return errors for clearly invalid requests — such as an unknown `taskId`. The ack-only design is about avoiding synchronous reads of task state in the success path, not about suppressing errors that the server can detect at request time. Returning errors for invalid inputs gives clients a faster signal that something is wrong, rather than forcing them to discover the problem indirectly through subsequent `tasks/get` polls.

### Composition with Multi Round-Trip Requests

The following new requirement is introduced:

> Server implementations that use multi round-trip requests in conjunction with task creation (for example, a tool that requires elicitation over `InputRequiredResult` before creating a task) **SHOULD** resolve all MRTR exchanges *synchronously* before responding with a `CreateTaskResult`.

A `tools/call` that supports both MRTR ([SEP-2322](./2322-MRTR.md)) and this extension may use them sequentially by sending one or more `InputRequiredResult` exchanges to gather input synchronously, followed by a `CreateTaskResult` to hand off to asynchronous execution. This composition is a consequence of the `resultType` discriminator — each response is independently typed and the client switches behavior based on the value it receives, *without* maintaining any state between the two modes. Prohibiting this would require imposing an artificial constraint with no protocol-level mechanism to enforce it, since the client is unaware that the server will create a task ahead of time.

The two flows maintain separate state despite sharing field names. The MRTR phase ends when the server returns any non-`"input_required"` `resultType`, at which point its `inputRequests` keys are consumed. The task phase begins with `CreateTaskResult` and maintains *its own* `inputRequests` keys independently. Key uniqueness for task `inputRequests` is scoped to the lifetime of the task and does not extend to keys from the preceding MRTR phase. Clients do not need to deduplicate across the two flows.

## Backward Compatibility

The experimental tasks feature in the `2025-11-25` release is **not wire-compatible** with this extension. Implementations that need to interoperate with both surfaces can shim at the SDK level by implementing the experimental and extension flows in parallel and dispatching on the negotiated protocol version and the client capability the peer declared. The following table summarizes the expected behavior for each permutation:

| Protocol Version | `tasks.*` (legacy) | `io.modelcontextprotocol/tasks` |
| - | - | - |
| `2025-11-25` | Legacy experimental tasks per the `2025-11-25` specification. The client opts into task augmentation per request via the `task` parameter on `CallToolRequest`; the server uses `tasks/result`, `tasks/get`, `tasks/cancel`, and (where supported) `tasks/list` per that specification. This extension does not apply. | This extension is not defined under the `2025-11-25` protocol version. Servers **MUST NOT** treat this capability as enabling tasks under that protocol version; requests proceed as if the client had declared no task capability at all. |
| `2026-06-30` | The legacy capability is not part of this extension. Servers **MUST** treat clients declaring only the legacy capability as non-declaring with respect to this extension. Servers that simultaneously support the `2025-11-25` Tasks specification alongside this extension **SHOULD** continue to permit `tasks/get` and `tasks/cancel` requests from such clients to operate on tasks created under that flow. | The canonical case. Full task lifecycle as specified in this document, with the following wire-level differences from the `2025-11-25` experimental feature:<ul><li>`tasks/result` is removed; clients calling it **MUST** receive `-32601` (Method Not Found).</li><li>The `task` parameter on `CallToolRequest` is removed; servers **MUST** ignore it (treat the field as unknown) rather than using it as an opt-in.</li><li>The `tasks.requests.*`, `tasks.cancel`, and `tasks.list` capability declarations are not part of this extension. Servers that previously advertised these **MUST** migrate to declaring `io.modelcontextprotocol/tasks`, and **MUST NOT** continue to advertise the legacy capabilities under any protocol version that includes this extension.</li></ul> |

A server that returns the standard `CallToolResult` shape — i.e., never elects to create a task — remains fully spec-compliant under this extension. Clients that have negotiated the extension **MUST** handle both result shapes for any augmented request.

## Security Implications

* **Task ID unguessability.** A server **MAY** use task IDs as bearer tokens for a server's stored state. Servers **MUST** generate them with sufficient entropy that a third party cannot enumerate or guess them.
* **Auth binding.** Servers **MUST** perform authentication and authorization checks on each task-related request to ensure that the client has permission to access a task.
* **Cross-caller correlation.** Because there is no `tasks/list`, a server cannot inadvertently leak the existence of one caller's tasks to another. This is an improvement over the `2025-11-25` tasks specification, in which a poorly-scoped list could expose unrelated task IDs.
* **Input-request trust model.** `inputRequests` carry elicitation and sampling payloads from the server through the client to the user or model. Hosts **MUST** apply the same trust model to these payloads as they would to standard elicitation/sampling requests. A task is not a higher-trust channel.

## Reference Implementation

Implemented in [mcpkit](https://github.com/panyam/mcpkit/blob/02cfbe0d2cada8167b9043b9130804c8638b0aa5/core/task_v2.go) (see [usage example](https://github.com/panyam/mcpkit/tree/02cfbe0d2cada8167b9043b9130804c8638b0aa5/examples/tasks-v2)).