# SEP-3392: Extension Lifecycle
Source: https://modelcontextprotocol.io/seps/3392-extension-lifecycle

Extension Lifecycle

Final

Process

> [!NOTE]
>
> This SEP has reached Final status and is preserved as a historical record of
> the design as accepted. Changes made to the protocol after finalization are
> not reflected here. Refer to the [current
> specification](/specification/latest) and its changelog for authoritative
> requirements.

| Field | Value |
| - | - |
| **SEP** | 3392 |
| **Title** | Extension Lifecycle |
| **Status** | Final |
| **Type** | Process |
| **Created** | 2026-09-25 |
| **Author(s)** | Peter Alexander ([@pja-ant](https://github.com/pja-ant)) |
| **Sponsor** | [@pja-ant](https://github.com/pja-ant) |
| **PR** | [#3392](https://github.com/modelcontextprotocol/modelcontextprotocol/pull/3392) |

***

## Abstract

This SEP gives MCP extensions a maturity lifecycle. An extension starts as Experimental, may advance to Beta, and then either becomes Stable as an extension or is promoted into the core specification. The directory that holds the extension's specification shows the stage (`specification/experimental/`, `specification/beta/`, `specification/stable/`). One `ext-<area>` repository can therefore hold extensions at different stages, and no repository is renamed when a stage changes. The stage decides which protocol changes are allowed, who approves them, and what stability implementers can expect.

Experimental and Beta extensions iterate with Extension Maintainer approval only, and may make breaking changes. Entering Beta and entering Stable each require an Extensions Track SEP. A Stable extension changes only when a new core protocol revision is released. Promotion to the
core specification requires a Standards Track SEP.

This SEP updates the extension lifecycle defined in [SEP-2133](./2133-extensions.md). It does not change how extensions are negotiated.

## Motivation

SEP-2133 defines two kinds of extension: an experimental extension in an `experimental-ext-` repository with no stability promise, and an official extension in an `ext-` repository that graduated through an Extensions Track SEP. It has no notion of maturity, and two problems
follow.

**Official extensions carry no stability signal.** An Extensions Track SEP is the only gate, and once an extension is official, SEP-2133 lets its maintainers change it at any time without Core Maintainer review. An implementer cannot tell whether an official extension is settled
or still being reworked. Extensions signal maturity in different, undefined words: `ext-auth` uses `specification/stable/` and `specification/draft/`, `ext-tasks` labels its schema snapshots "Stable" and "Development", and `ext-skills` publishes `specification/stable/`.

**Change points for official extensions are undefined.** SEP-2133 lets extension maintainers change an official extension whenever they choose, and requires a new identifier for every breaking change. Implementers need predictable moments when behavior may change. The protocol
already provides one, because every request declares a protocol revision, and [SEP-2663](./2663-tasks-extension.md) already defines extension behavior per protocol revision.

[SEP-2596](./2596-spec-feature-lifecycle-and-deprecation.md) left "feature maturity tiers" as an open question and pointed to the alpha/beta/GA model in Kubernetes. This SEP answers that question for extensions.

## Specification

### Stages

| Stage | Location | Protocol changes | Changes approved by | Entry | What implementers can expect |
| - | - | - | - | - | - |
| **Experimental** | `specification/experimental/<name>`, or an `experimental-ext-<name>` repository | Any change, at any time, without notice | Extension Maintainer | An Extension Maintainer adds it, or any Maintainer creates an `experimental-ext-` repository | Nothing. The design may change or disappear. |
| **Beta** | `specification/beta/<name>` | Any change, with breaking changes expected to be rare | Extension Maintainer | Extensions Track SEP | Real usage is welcome. Breaking changes are documented. |
| **Stable** | `specification/stable/<name>` | Only with a new core protocol revision | Extension Maintainer | Second Extensions Track SEP | Behavior is fixed within a protocol revision. |
| **Core** | `specification/archived/<name>` | As for the core specification | Core Maintainers | Standards Track SEP | As for the core specification. |

Locations are paths inside an `ext-<area>` repository. See [Repositories and directories](#repositories-and-directories).

```mermaid theme={null}
flowchart LR
    Exp["Experimental<br/>specification/experimental/"]
    Beta["Beta<br/>specification/beta/"]
    Stable["Stable<br/>specification/stable/"]
    Core["Core specification<br/>(extension archived)"]

    Exp -->|"Extensions Track SEP"| Beta
    Beta -->|"Extensions Track SEP"| Stable
    Beta -->|"Standards Track SEP"| Core
    Stable -->|"Standards Track SEP"| Core
```

An extension MUST NOT skip Beta, unless the Core Maintainers waive the requirement by a recorded vote. Extensions that are official when this SEP is finalized are classified in [Transition](#transition).

### Roles

An **Extension Maintainer** is a maintainer of the extension's repository who is listed in that repository's `MAINTAINERS.md`, as `ext-tasks` already does. As SEP-2133 provides for repository maintainers, the Core Maintainers appoint Extension Maintainers, who are normally the
leads of the associated Working Group, or the facilitators of the associated Interest Group. Every extension MUST have at least one Extension Maintainer.

"Extension Maintainer approval" means a pull request approved by at least one Extension Maintainer who is not its author. Extension Maintainers SHOULD coordinate changes through the associated Working Group or Interest Group, following its [decision-making process](https://modelcontextprotocol.io/community/working-interest-groups#making-decisions).

The Core Maintainers keep the authority SEP-2133 gives them over every extension, including the ability to modify, deprecate, archive or remove it. Lead Maintainers retain veto authority over each Core Maintainer decision in this SEP, per the
[governance roles](https://modelcontextprotocol.io/community/governance#roles).

### Repositories and directories

An official extension lives in an `ext-<area>` repository, which MAY group related extensions as SEP-2133 allows. The extensions in one repository MAY be at different stages. The repository name does not show a stage, and does not change when a stage changes.

Inside the repository, the stage is the directory that holds the extension's specification. For example (the extension names are illustrative):

```
ext-tasks/
  specification/
    experimental/
      partial-results.md
    beta/
      steering.md
    stable/
      tasks/
        2026-07-28/
        draft/
    archived/
```

* Each extension's specification MUST be at `specification/<stage>/<name>`, where `<stage>` is `experimental`, `beta` or `stable`, and `<name>` is a file or a directory. An extension MUST NOT appear under more than one stage directory.
* The stage directory MUST match the extension's stage, and is the only required marker of it. The layout below `<name>` is for the Extension Maintainers to decide, except as [Stable](#stable) requires for revisions.
* A stage change is a move from one stage directory to another, or to `specification/archived/`. An Extension Maintainer opens a pull request that makes the move and links the SEP that the change requires, if any, and a Core Maintainer approves it. This is the only change to an extension repository that needs Core Maintainer approval.
* An Extension Maintainer MAY add a new extension under `specification/experimental/` with Extension Maintainer approval only.
* GitHub does not redirect a moved path. The Extension Maintainers update the links that a move breaks.
* Schemas, SDK packages, examples and other supporting files MAY live elsewhere in the repository. Where they belong to one extension, they SHOULD say which.
* `specification/archived/` holds extensions that have been promoted to Core or have ended. See [Core](#core) and [Ending an extension](#ending-an-extension).

**Experimental repositories.** The `experimental-ext-<name>` repositories that SEP-2133 defines remain. Any Maintainer MAY create one. Everything in it is Experimental, so it needs no stage directories. An extension in an experimental repository enters Beta by moving into an `ext-<area>` repository, under `specification/beta/`. That repository is an existing one for the area, or a new one that the Core Maintainers create. The Core Maintainers MAY create it by renaming the experimental repository, as they did for `ext-tasks` and `ext-skills`.

The following apply at every stage:

* Every extension MUST stay associated with a Working Group or Interest Group, as SEP-2133 requires.
* The licensing, contributor license grant, trademark and antitrust terms of SEP-2133 apply.
* Each extension MUST be listed on the extensions page of the MCP website with its current stage, and a Beta extension with its intended destination.

SDKs keep the autonomy SEP-2133 gives them. Extensions stay disabled by default and require explicit opt-in, at every stage.

### Experimental

An Experimental extension is a prototype. An Extension Maintainer MAY add one under `specification/experimental/` in an existing `ext-<area>` repository, and any Maintainer MAY create an `experimental-ext-<name>` repository. Either can happen before or after a SEP is drafted.

* Extension Maintainers MAY merge any change, including breaking changes, without notice, deprecation or Core Maintainer review.
* Implementers MUST NOT expect two revisions of the extension to be compatible. They SHOULD pin to a tag or commit.

Core Maintainers retain the ability to archive an Experimental extension, or an experimental repository, at any time.

### Beta

A Beta extension is one the Core Maintainers are willing to have implementers try. The goal is real usage: implementers learn what needs to change, and the design iterates.

**Entry.** An Extension Maintainer, or the Working Group, submits an Extensions Track SEP under SEP-2133 and the [SEP guidelines](https://modelcontextprotocol.io/community/sep-guidelines). It is reviewed like a Standards Track SEP, and SEP-2133 already requires it to identify the
Working Group and Extension Maintainers and to have a reference implementation in an official SDK. When the SEP is accepted, the extension moves to `specification/beta/<name>`, as [Repositories and directories](#repositories-and-directories) describes.

**Intended destination.** The Beta SEP SHOULD state whether the extension is intended to become Stable or to be promoted to Core. The destination is a signal to implementers, not a commitment. Extension Maintainers MAY change it during Beta, and the SEP that moves the extension out of Beta decides. A change of intended destination SHOULD be announced like a breaking change.

**Iteration.** After entry, Extension Maintainers approve changes without further Core Maintainer review.

* Extensions SHOULD prefer additive changes, such as new optional fields or capability flags, over breaking changes.
* Breaking changes are allowed but SHOULD be infrequent and SHOULD be batched.
* Every breaking change MUST appear in a changelog with the revision that introduces it.
* Extension Maintainers SHOULD announce a breaking change in the Working Group or Interest Group channel before merging it.
* Extension Maintainers SHOULD maintain a public list of known implementations and the feedback received from them. This list is the evidence for the next stage.

**Exit.** A Beta extension advances to Stable or Core, or is archived.

### Stable

A Stable extension is a released, maintained part of the MCP ecosystem that lives outside the core specification.

**Entry.** An Extension Maintainer, or the Working Group, submits a second Extensions Track SEP. It follows the same review and acceptance process as a Standards Track SEP. The SEP MUST:

* Link the Beta SEP and the extension's location, and show that the extension has been in real use, through the known-implementations list.
* Show two independent implementations, at least one client-side and one server-side, that interoperate.
* Carry a conformance scenario that meets the requirements of [SEP-2484](./2484-conformance-tests-required-for-final-seps.md) for a Standards Track SEP, unless the extension has no observable protocol behavior. This SEP extends SEP-2484 to Extensions Track SEPs that move an
  extension to Stable.

When the SEP reaches Final, the extension moves to `specification/stable/<name>`, and the Extension Maintainers publish the first Stable revision.

**Revisions.** A Stable extension is published as revisions keyed to core protocol revisions, for example a `specification/stable/<name>/2026-07-28/` snapshot beside a `specification/stable/<name>/draft/` directory.

* A published revision is immutable.
* The extension MAY change only by publishing a new revision together with, or after, a new core protocol revision is released as Current. Proposed changes accumulate in `draft/` and are visible to implementers before they take effect.
* Extension Maintainer approval is sufficient for a new revision. The Core Maintainers do not review it.
* Editorial fixes that do not change the requirements on any implementation MAY be made to a published revision at any time.

**Compatibility.** See [Identifiers and compatibility](#identifiers-and-compatibility).

**Exit.** A Stable extension may be promoted to Core or deprecated.

### Core

An extension that belongs in the core protocol is promoted by a Standards Track SEP, reviewed like any other. The proposal MAY come from a Beta or a Stable extension. The SEP MUST cite the extension's repository and location.

The feature becomes part of the core protocol in a specific core protocol revision R, for example `2027-01-01`. Once R is released, the following rules apply:

* **R or later.** For a request that declares R or later, the feature is core behavior. It applies whether or not the extension identifier is advertised, so a server responding under R or later does not need to advertise the extension or respond with it.
* **Earlier than R.** For a request that declares an earlier revision, the extension applies as defined by its final revision. A client that still supports earlier revisions SHOULD keep advertising the extension identifier, so that a server that does not yet support R can fall
  back to the extension behavior.
* **When to stop.** A peer stops advertising the extension when it no longer supports any revision earlier than R. There is no separate sunset period.
* **Differences.** The core behavior MAY differ from the extension. The SEP MUST define the differences, so that each protocol revision has one defined behavior.

When the SEP reaches Final, the specification text lands in the core draft. The extension keeps its current stage until R is released as Current. The extension then moves to `specification/archived/<name>`, with a notice at the top that points to the core specification section and the SEP. The archived copy keeps the extension's final revision, which remains the definition for earlier protocol revisions. From that point every change is a core specification change. Other extensions in the same repository are not affected.

### Ending an extension

* **Withdrawal or inactivity.** An Extension Maintainer MAY withdraw an Experimental or Beta extension, and it then moves to `specification/archived/`. The Core Maintainers MAY archive an Experimental or Beta extension that has had no merged change and no Working Group or Interest Group activity for six months.
* **Deprecation.** A Stable extension is deprecated by an Extensions Track SEP, with the requirements, minimum window and Tier 1 SDK obligations that SEP-2596 sets for a core feature. It stays under `specification/stable/` while deprecated, and moves to `specification/archived/` when it is removed.

An archived extension keeps its name, identifier and history, with a notice at the top that says why it was archived. The Core Maintainers archive a repository when every extension in it is archived, and archive an `experimental-ext-<name>` repository as a whole.

### Identifiers and compatibility

This section replaces the rule in SEP-2133 that every breaking change MUST use a new identifier.

* An extension's identifier is fixed when the extension is created and does not change when its stage changes.
* **Experimental and Beta.** Extensions SHOULD prefer additive changes, such as new optional fields or capability flags in the settings object, over breaking changes. Breaking changes keep the same identifier, and the identifier carries no compatibility promise between revisions.
  An extension that makes a breaking change SHOULD add or increment a `revision` string in its settings object so that peers can detect a mismatch. An absent `revision` means the initial revision. A peer that receives a `revision` it does not know SHOULD NOT enable the extension.
* **Stable.** Breaking changes appear only in a new revision, keyed to a core protocol revision. The behavior of the extension for a peer pair is the behavior defined for the protocol revision they negotiate. A revision MUST NOT change the behavior already defined for an earlier
  protocol revision. No new identifier is needed. A new identifier is used only when the old and new behavior must coexist under one protocol revision.
* An extension specification MUST state which protocol revisions each of its revisions applies to.
* Implementers of all stages SHOULD treat extension data received from a peer as untrusted, as SEP-2133 requires.

### Transition

When this SEP reaches Final:

* `docs/extensions/overview.mdx` and the Extensions Track description in `docs/community/sep-guidelines.mdx` are updated to match this SEP.
* The extensions page lists each extension with its stage.
* The extensions in existing repositories are classified as follows. No repository is renamed. The Extension Maintainers of each `ext-` repository move its specification into the stage directory shown, and a Core Maintainer approves the move.

| Repository | Stage at Final | Specification moves to |
| - | - | - |
| `ext-apps`, `ext-auth` | Stable | `specification/stable/` |
| `ext-skills`, `ext-tasks` | Beta | `specification/beta/` |
| `ext-server-card` | Beta | `specification/beta/` |
| `experimental-ext-interceptors`, `experimental-ext-variants`, `experimental-ext-triggers-events`, `experimental-ext-tool-annotations` | Experimental | No change |

* The classified extensions need no new SEP. Their existing SEPs, including SEP-2127 for `ext-server-card`, count as the SEP for the stage assigned, and they keep their identifiers and wire behavior. Their existing SEPs do not state an intended destination, so the Extension Maintainers of each Beta extension record one on the extensions page.
* Extensions classified as Stable follow the revision rules from Final. Their next revision is keyed to the next core protocol revision, and their existing published specifications keep their content.
* Dated snapshots and `draft/` directories that sit directly under `specification/` today, as in `ext-apps` and `ext-tasks`, move under the extension's own directory, for example `specification/beta/tasks/2026-07-28/`.
* `ext-auth` keeps hosting several extensions, and each is classified as Stable. Its `specification/stable/` and `specification/draft/` directories hold different extensions today. Both extensions move under `specification/stable/`, and each gets its own `draft/` directory.
* `ext-skills` publishes `specification/stable/` today, where "stable" means the released revision. Its specification moves to `specification/beta/`.
* An `experimental-ext-` repository that hosts several Experimental extensions, such as `experimental-ext-tool-annotations`, is unchanged. An extension in it that requests Beta moves to an `ext-<area>` repository, and the others stay.

## Rationale

**Why put the stage in a directory, and not in the repository name?** An earlier draft of this SEP used the repository name (`experimental-ext-<name>`, `beta-ext-<name>`, `ext-<name>`). That allows one stage per repository, but one area often holds work at several stages. The Tasks and Events Working Group plans to stabilize the current Tasks extension while steering and intermediate results incubate beside it ([agents-wg#29](https://github.com/modelcontextprotocol/agents-wg/pull/29)), and `ext-auth` already keeps one extension under `specification/stable/` and another under `specification/draft/`. With stages in repository names, each of those would need a second repository with its own maintainers file, issues and packages. A directory lets them share one. It also avoids renames, which GitHub redirects but which break package names and module paths at every stage change.

The directory is still visible in every link to the specification, which a README banner or front-matter label would not be. There are two costs. GitHub does not redirect a moved path, so links to the old path on the default branch break. Links to a tag or commit do not break, and the extensions page on the MCP website is the stable entry point. A move also needs only write access, where a rename needs administrator access. This SEP therefore requires a Core Maintainer to approve the move.

**Why does Beta need a SEP, but iteration inside Beta does not?** Beta is the first stage where the project's name stands behind an extension, so it gets the full review that SEP-2133 already requires for official extensions. Iteration after that follows the reasoning in
SEP-2133: routing every change through Core Maintainer review would bottleneck extensions on a process that already takes months.

**Why a second SEP for Stable?** Stable is a stronger promise than Beta: behavior is fixed within a protocol revision. A second review lets the Core Maintainers judge the evidence from Beta (real usage, independent implementations and conformance) before making that promise.

**Why can a Stable extension change only with a core protocol revision?** Implementers need known dates for behavior changes. Because every request declares its protocol revision, tying extension revisions to core revisions gives a change a place to take effect without breaking
peers on an earlier revision. It also matches current practice: `ext-tasks` snapshots its schema by core revision, and `ext-skills` pins its stable specification to `2026-07-28`.

**Why is Beta required before Stable?** The purpose of Beta is real usage before the project commits to a design. The Stable evidence is easier to gather during Beta, and a Beta extension is cheap to change if the evidence shows a problem. The Core Maintainers can still waive the
requirement.

**Why does a Beta extension state an intended destination?** The two exits from Beta set different expectations. An extension heading for Core will later be defined by core protocol revisions and its identifier will stop being advertised, while one heading for Stable stays an extension. Implementers deciding how deeply to adopt a Beta extension need to know which to expect. The destination is not binding, because Beta exists to gather the evidence that decides it.

**Why does the extension stay advertised after promotion to Core?** Protocol revisions are negotiated per request, so a client cannot know in advance whether a server supports R. Advertising the extension lets the same client work with servers on either side of R, and the core
behavior needs no negotiation once both sides are on R.

**Alternatives considered.**

* *Put the stage in the repository name (`experimental-ext-<name>`, `beta-ext-<name>`, `ext-<name>`).* It limits a repository to one stage, so an area with work at several stages needs several repositories, and it renames the repository at every stage change. See the first question above.
* *Put the extension first and the stage second, for example `tasks/beta/spec.md`.* It keeps an extension's path prefix fixed across stages, but a reader cannot list everything at one stage, and the stage sits deeper in every link.
* *Beta by Core Maintainer vote instead of a SEP.* Lighter, but it creates a second, unwritten approval path for official extensions and leaves no written record of the design.
* *Give Experimental and Beta extensions a distinct identifier, for example `io.modelcontextprotocol.experimental/<name>`.* It makes the stage visible on the wire, but every stage change would force implementers to change code and identifiers. The `revision` setting gives most of
  the benefit at less cost.
* *Require a new identifier for every Stable breaking change (SEP-2133 as written).* It leaves old and new behavior coexisting indefinitely and forces both to be implemented. Keying behavior to the negotiated protocol revision reuses a mechanism the protocol already has.

**Prior art.** Kubernetes moves features through [alpha, beta and GA stages](https://kubernetes.io/docs/reference/command-line-tools-reference/feature-gates/) with different stability promises and
[deprecation windows](https://kubernetes.io/docs/reference/using-api/deprecation-policy/), which [SEP-2596](./2596-spec-feature-lifecycle-and-deprecation.md) already cites. OpenTelemetry Collector components carry
[development, alpha, beta and stable stability levels](https://github.com/open-telemetry/opentelemetry-collector/blob/main/docs/component-stability.md). The Node.js [Stability Index](https://nodejs.org/api/documentation.html#stability-index) marks APIs as experimental or stable,
among other levels.

## Backward Compatibility

This SEP changes process only, and changes no message on the wire.

* It replaces the identifier rule and the creation, iteration and promotion steps of SEP-2133 with the rules above.
* No repository is renamed, so repository URLs, package names and module paths do not change.
* Existing Experimental repositories are unchanged.
* `ext-skills`, `ext-tasks` and `ext-server-card` are classified as Beta. Their identifiers and wire behavior do not change. Their specifications move to `specification/beta/`, which breaks links to the old paths on the default branch.
* `ext-apps` and `ext-auth` are classified as Stable, and their specifications move to `specification/stable/`. From Final, changes to their published specifications wait for a core protocol revision.

## Security Implications

Experimental and Beta extensions iterate without Core Maintainer review, so an insecure design can be implemented before anyone with security expertise reads it. The controls are:

* Extensions stay disabled by default at every stage, so an implementer opts in deliberately.
* Beta entry requires an Extensions Track SEP, including its Security Implications section, and Stable entry requires a second full SEP review.
* An extension enters `specification/beta/` or `specification/stable/` only through a pull request that a Core Maintainer approves, so an extension cannot show a stage that no SEP has granted.
* Stable changes take effect only with a core protocol revision, and are visible in `draft/` beforehand.
* Core Maintainers keep the authority to archive an extension at any stage, for example when a vulnerability is reported.

Allowing breaking changes under one identifier at Experimental and Beta stages means two implementations built against different revisions can negotiate the extension and then misparse each other's data. Implementations MUST validate extension data (SEP-2133), and the `revision`
setting, where present, lets a peer refuse a revision it does not know.

## Reference Implementation

This is a Process SEP and has no protocol implementation. On reaching Final it lands the documentation changes and directory moves listed in [Transition](#transition).