# SEP-3398: Release Cycle Updates
Source: https://modelcontextprotocol.io/seps/3398-release-cycle-updates

Release Cycle Updates

Accepted

Process

| Field | Value |
| - | - |
| **SEP** | 3398 |
| **Title** | Release Cycle Updates |
| **Status** | Accepted |
| **Type** | Process |
| **Created** | 2026-09-17 |
| **Accepted** | 2026-10-14 |
| **Author(s)** | Kurtis Van Gent ([@kurtisvg](https://github.com/kurtisvg)) |
| **Sponsor** | Kurtis Van Gent ([@kurtisvg](https://github.com/kurtisvg)), on behalf of the Core Maintainers |
| **PR** | [#3398](https://github.com/modelcontextprotocol/modelcontextprotocol/pull/3398) |

***

## Abstract

This proposal establishes a predictable release cycle for the Model Context Protocol (MCP). Specification releases occur every six months, generally on the last Tuesday of March and September. Each release has an eight-month cycle: two months of planning, a defined Core Maintainer review window, and stabilization before publication. Successive cycles overlap by two months.

A Working Group or the Core Maintainer group sponsors each SEP. Proposal development continues year-round, and all SEP types use the scheduled Core Maintainer review window. Release-bound proposals must be Final and merged by soft freeze. SDK implementation begins after acceptance. Unfinished proposals move to a later cycle without moving the release date.

A primary and secondary release manager coordinate each cycle, with the secondary becoming primary for the following release. The proposed transition moves the December 2026 release target to late March 2027, followed by the recurring cadence.

## Motivation

Contributors need to know when priorities are set, when proposals can receive a decision, and when implementations must be ready. Core Maintainers have limited review capacity, while Working Groups and SDK maintainers need enough time to develop proposals, test implementations, and resolve ambiguities before a specification is released.

The current [SEP guidelines](https://modelcontextprotocol.io/community/sep-guidelines) define sponsorship, review, acceptance, and finalization, but do not connect those stages to a recurring release calendar. The [SDK tiering policy](https://modelcontextprotocol.io/community/sdk-tiers) expects Tier 1 support before a specification release, with timelines agreed per release. Explicit milestones make that coordination predictable.

The Core Maintainers established this proposed process during the latest Core Maintainer Day at MCPCon Europe. This SEP formalizes that proposal. Unfinished proposals move to the next release.

## Specification

### Release Cadence Overview

MCP generally publishes specification releases on the last Tuesday of March and September. Release managers confirm the exact date in each cycle's published calendar. Each cycle begins eight calendar months before its target release date. The first two months are dedicated to planning, and the final two months overlap planning for the following release.

All release milestones are expressed in calendar months before release, including half-month intervals. These offsets set the planning targets; the published release calendar defines the exact dates and deadlines.

| Milestone | Timing before release | Outcome |
| - | - | - |
| Planning begins | 8 months | Propose a roadmap and gather maintainer and WG feedback. |
| CM review opens | 6 months | Publish priorities and begin scheduled SEP reviews. |
| Soft freeze | 2.5 months | Close review and freeze scope to Final, merged SEPs. |
| Next-cycle planning | 2 months | Begin planning the following release. |
| SDK beta | 1.5 months | Publish Tier 1 SDK betas for ecosystem testing. |
| Hard freeze | 1 month | Restrict specification changes to emergencies. |
| Release | 0 months | Publish the specification, release notes, and readiness guidance. |

The two cycles below share one month axis. **Late January through late March is the two-month overlap:** the March release is stabilizing while planning for the September release is underway. The diagram illustrates the recurring cadence; its dates are schematic, and the published release calendar supplies exact deadlines.

```mermaid theme={null}
---
config:
    gantt:
        displayMode: compact
        leftPadding: 140
---
gantt
    title Eight-month cycles, six months between releases
    dateFormat YYYY-MM-DD
    axisFormat %b
    tickInterval 1month
    todayMarker off

    section March release
    Planning      :march_plan, 2027-07-28, 2027-09-28
    CM review     :march_review, 2027-09-28, 2028-01-13
    Stabilization :march_stabilize, 2028-01-13, 2028-03-28

    section September release
    Planning      :september_plan, 2028-01-28, 2028-03-28
    CM review     :september_review, 2028-03-28, 2028-07-12
    Stabilization :september_stabilize, 2028-07-12, 2028-09-26

    section Releases
    March         :milestone, march_release, 2028-03-28, 0d
    September     :milestone, september_release, 2028-09-26, 0d
```

The following cycle's planning ends and its CM review window opens on the current release day. For a September release, the same overlap runs from late July through late September while the following March cycle begins planning. SDK beta and freeze timings are listed in the milestone table above.

### Release Management

Each release has a primary and secondary release manager. Release managers are Maintainers who self-nominate and are selected by affirmative votes from more than half of all eligible Core Maintainers (CMs). Voter eligibility follows [Voting and Recorded Outcomes](#voting-and-recorded-outcomes).

Core Maintainers give both release managers the access needed for their duties, including repositories, release tooling, the review queue, and communication channels, and invite them to all CM meetings.

A manager serves as secondary for one cycle and primary for the next. CMs select an incoming secondary before planning for the following release begins.

The primary is accountable for the release calendar, review scheduling, scope tracking, freeze coordination, SDK readiness, publication, and communication. The secondary participates in that work, maintains the queue and handoff notes with the primary, and learns the release procedures. Release managers coordinate and escalate decisions; SEP acceptance and exception authority remain with the roles specified in this SEP.

If a manager becomes unavailable, CMs select a replacement through the same nomination and voting process and record the revised assignments.

After the first release under this process, release managers publish a retrospective covering queue wait times, readiness at soft freeze, SDK beta availability, emergency changes, and manager workload during overlap. Substantive changes to this process follow the SEP workflow.

### Planning — 8 Months Before Release

Planning begins 8 months before release and runs until the CM review window opens at 6 months before release. At the start of planning, release managers publish exact milestone dates and cutoff times for the cycle.

During planning, Core Maintainers propose a roadmap, gather feedback from maintainers and Working Groups (WGs), and publish priorities covering a six-to-twelve-month horizon. Planning identifies dependencies across WGs and SDKs. Roadmap inclusion establishes review priority without guaranteeing acceptance or inclusion in a particular release.

### CM SEP Review — 6 to 2.5 Months Before Release

The CM review window opens six months before release and closes at soft freeze. It applies to Standards Track, Extensions Track, Process, and Informational SEPs. Scheduled pre-reviews and formal reviews take place within this window. Queue submissions can be made throughout the year.

WGs continue drafting, prototyping, gathering community feedback, and conducting internal reviews throughout the cycle. Specification changes for later releases remain in proposal branches or PRs until the current release is published.

Process and Informational SEPs can take effect after acceptance and completion of their implementation requirements. Extensions retain their own publication lifecycle. Their CM review timing follows this SEP, while specification freezes apply to the scope of the specification release being prepared.

#### Sponsorship and Submission

SEPs require sponsorship from a Working Group or the Core Maintainer group before formal review. A named representative acts on the sponsoring group's behalf. Sponsorship supports bringing the proposal to review; formal acceptance requires a separate decision.

* **WG sponsorship:** Develop the proposal in a publicly readable WG-designated repository or fork and obtain approval through the existing [WG decision-making process](https://modelcontextprotocol.io/community/working-interest-groups#making-decisions). The WG lead records the decision and unresolved concerns, then submits the ready SEP to the [SEP review queue](https://voting.modelcontextprotocol.io/p/seps).
* **Core Maintainer group sponsorship:** The Core Maintainers agree to sponsor the proposal and designate a CM to represent the group. That representative records the sponsorship decision, consults relevant WGs, and submits the ready SEP to the same queue. No separate WG approval is required.

Before queue submission for formal review, both paths require a canonical SEP PR in the main MCP repository. Use a placeholder number until that PR supplies the SEP number, following [SEP-1850](https://modelcontextprotocol.io/seps/1850-pr-based-sep-workflow). WG-sponsored PRs link to the WG review and approval; proposals sponsored by the Core Maintainer group may start directly in the main repository. Record the sponsoring group's decision and consultation with affected WGs in the PR.

The SEP's Sponsor field names the Maintainer or Core Maintainer acting on the sponsoring group's behalf and responsible for status, labels, and implementation tracking. A qualified WG lead may fill this role; for Core Maintainer group sponsorship, the designated CM does so.

Both paths follow the same queue, review schedule, and acceptance requirements. When a SEP is selected for discussion, the release manager invites the WG lead or designated CM, as applicable, and all SEP authors to the CM meeting.

#### Review Queue and Scheduling

Release managers maintain the public [SEP review queue](https://voting.modelcontextprotocol.io/p/seps). Each entry records a link to the proposal, sponsoring group and representative, named maintainer sponsor when assigned, requested review type, readiness date, roadmap alignment, and target review cycle. Formal review entries link to the canonical upstream SEP PR. Pre-review entries may link to an initial proposal without an upstream SEP number or completed group approval.

A WG lead or designated CM may request optional pre-review to discuss direction, dependencies, and major concerns before investing in a complete proposal. Pre-review provides guidance and does not grant acceptance or reserve release scope.

For each agenda, release managers prioritize ready formal reviews, then pre-reviews. Within each category, roadmap-aligned proposals come first, followed by readiness date, oldest first. Record the reason for any scheduling exception in the queue. A proposal returned for substantive revision receives a new readiness date when resubmitted; a ready proposal deferred solely for lack of agenda time retains its readiness date.

Formal reviews take place at regular Core Maintainer meetings during the review window. For each formal review:

1. **Two weeks before the meeting:** Release managers select ready proposals with Core Maintainers and publish the agenda and proposal links.
2. **During the preceding week:** Reviewers leave asynchronous comments. Authors and sponsors respond and identify questions requiring discussion.
3. **At the meeting:** The author, WG lead, or designated CM presents the proposal, remaining questions, and available implementation feedback.
4. **After the presentation:** Open the recorded vote described below, then publish the outcome and required follow-up on the SEP PR and in the queue.

Scheduled votes must conclude and pass before the applicable soft or hard freeze. Release-bound SEPs must be Final and merged before soft freeze; subsequent corrections must be merged before hard freeze. All applicable requirements, including conformance tests, must be met before merging. Changes after hard freeze require emergency approval. Queue placement guarantees neither review time nor release inclusion.

#### Voting and Recorded Outcomes

After presentation, the named maintainer sponsor opens a recorded seven-calendar-day vote in the maintainer Discord server and links the voting record from the SEP PR. The record identifies the proposal revision being voted on, the closing time, and eligible voters: the current Core Maintainer group, including Lead Maintainers and excluding emeritus members, as recorded when voting opens.

Acceptance requires affirmative votes from more than half of all eligible voters. Abstentions and absences do not count as approval, and a majority of those attending a meeting alone is insufficient. A majority voting to reject produces a rejection; otherwise a proposal that does not reach the acceptance threshold returns for revision or later review. The sponsor records the tally, decision, rationale, and follow-up on the SEP PR and updates its status under the existing guidelines.

The voting period remains open for all seven days, except for shortened emergency votes under [Hard Freeze](#hard-freeze-%E2%80%94-1-month-before-release). A material change to the proposal during that period returns it for review rather than being accepted under votes cast on the earlier revision. A vote that cannot conclude before the review window closes is deferred to the next window without a partial result counting as acceptance.

The rules in effect when a vote concludes apply, even if voting began before a freeze. After soft freeze, only corrections within the frozen scope can proceed; after hard freeze, changes must meet the emergency criteria and full CM voting requirements. Approval does not exempt a change from the freeze rules in effect when it is merged.

Existing [Lead Maintainer authority](https://modelcontextprotocol.io/community/governance#roles) remains in effect. Where a proposal amends governance, the stricter proposal, comment-period, and approval requirements of [SEP-2085](https://modelcontextprotocol.io/seps/2085-governance-succession-and-amendment) apply.

#### Implementation After Acceptance

SDK maintainers should begin implementation as soon as a SEP is accepted. Early implementations and prereleases should feed ambiguities and interoperability findings back to the author, sponsor, relevant WGs, and Core Maintainers while changes can still be made.

SDK implementations are not required for a SEP to reach Final.

### Soft Freeze — 2.5 Months Before Release

At soft freeze, every SEP included in the specification release must be Final and its changes merged. This includes the specification text, applicable schema changes, changelog entry, completed reference implementation, and any conformance tests required by [SEP-2484](https://modelcontextprotocol.io/seps/2484-conformance-tests-required-for-final-seps). Acceptance alone does not meet the cutoff.

Release managers publish the frozen scope and deferred proposals. From soft freeze until hard freeze, changes are limited to bug fixes, polish, and clarifications within that scope. New features and substantial redesign move to a later cycle. Corrective changes follow normal review and applicable testing requirements.

An accepted proposal that misses finalization remains Accepted and is tracked for a later release. A proposal still awaiting a decision retains its existing status and returns to the queue. Deferral alone does not require repeating an acceptance vote, but a material redesign requires renewed review. Rejected proposals follow the existing rejection and resubmission process.

Release inclusion in a later cycle still depends on readiness and that cycle's scope. The release date does not move to accommodate unfinished proposals.

### Next-Cycle Planning — 2 Months Before Release

Planning for the following release begins 2 months before the current release, while the current release remains in stabilization. This is 8 months before the following release. The next cycle follows the planning process above, ending planning and opening its CM review window on the current release day.

During this two-month overlap, the current secondary release manager also serves as primary for the following cycle. They support current-release stabilization while leading next-cycle planning with the incoming secondary. The outgoing primary remains accountable for the current release through publication.

### SDK Beta — 1.5 Months Before Release

Tier 1 SDKs publish beta versions supporting the frozen specification scope 1.5 months before release, giving client and server developers half a month to report issues before hard freeze. Beta release notes identify the target specification release, available functionality, known gaps, and where to report feedback. SDK maintainers provide conformance results and outstanding blockers to the release managers.

This milestone covers features required by the SDK tiering policy; it does not make experimental features or extensions mandatory for Tier 1. Other SDKs are encouraged to join the beta milestone and continue to follow their existing tier commitments.

Release managers maintain a public readiness summary with SDK versions, conformance results, gaps, owners, and expected resolution dates. Missed beta or stable milestones are escalated to Core Maintainers and the SDK WG and disclosed in release guidance. An individual SDK delay does not postpone specification publication or automatically change that SDK's tier; tier decisions remain under the existing tiering policy.

### Hard Freeze — 1 Month Before Release

Hard freeze begins 1 month before release. Every change to the frozen specification requires approval through a full Core Maintainer vote. Only changes addressing critical security vulnerabilities or release-blocking correctness or interoperability defects are eligible for a vote. Feature additions and discretionary redesign do not qualify.

The primary release manager coordinates each exception through the normal PR workflow:

1. Confirm that the proposed change meets the emergency criteria above. Document the qualifying defect, why it cannot wait, the smallest proposed correction, and its effect on SDKs and release artifacts. Changes that do not meet the criteria must not be submitted for a vote.
2. The primary release manager opens a recorded vote for the corrective PR to the full Core Maintainer group. A separate SEP, SEP sponsor, or meeting presentation is not required.
3. Obtain review from affected implementation maintainers and run relevant regression and conformance checks before merging. Where observable protocol behavior changes, update applicable conformance coverage.
4. Record the vote, decision, validation results, and any changed implementation guidance. Notify affected SDK maintainers and update the readiness summary and release notes.

Emergency votes may take place and conclude outside the CM review window. The primary release manager may shorten the seven-day voting period when needed, notifying all eligible CMs of the deadline and reason. Approval still requires affirmative votes from more than half of all eligible CMs. Voter eligibility and Lead Maintainer authority follow [Voting and Recorded Outcomes](#voting-and-recorded-outcomes).

Approval and validation must be complete before merging. If a defect cannot be corrected safely in time, removing the affected new feature and its dependent changes also requires a qualifying emergency and approval through the same full CM vote. The remaining specification proceeds on schedule.

Security-sensitive details follow the existing [security reporting and disclosure process](https://modelcontextprotocol.io/community/security). Keep the decision and validation record in the restricted channel during an embargo and publish it when disclosure permits.

### Release — 0 Months Before Release

Tier 1 SDKs publish stable support before specification publication, consistent with their existing feature-support commitments.

On release day, publish the dated specification, release notes, implementation and migration guidance, and SDK readiness summary using the existing release procedures. Protocol versions retain their date-based format. Complete the handoff notes with outstanding issues and follow-up owners. The incoming primary continues leading the next cycle, whose review window now opens.

### Transition and Adoption

This SEP proposes moving the release previously targeted for December 2026 to March 30, 2027, the last Tuesday of March, subject to confirmation in the transition calendar. The last specification release was July 28, 2026. The first cycle uses the planning completed in August 2026.

Within two weeks of adoption, Core Maintainers select the initial primary and secondary through the nomination and voting process above, and those managers publish the transition calendar, review meetings, and exact freeze, beta, and release deadlines. The first primary need not have served a preceding secondary cycle. The transition calendar opens the first review window when the process becomes operational and closes it at the March release's calculated soft freeze. Only meetings that allow the full agenda lead time and voting period are scheduled.

Planning for September 2027 begins in late January 2027. Planning for March 2028 begins in late July 2027. Subsequent cycles follow the full recurring calendar.

Existing upstream SEP PRs remain valid and retain their numbers, discussions, and completed decisions. Before their next formal review, proposals obtain sponsorship from a WG or the Core Maintainer group and enter the queue; authors do not need to close and recreate their PRs in a WG repository. Already accepted proposals retain acceptance and must meet release-readiness requirements. This SEP itself is considered under the process in force before its adoption.

## Rationale

### Predictable Dates with Flexible Scope

A six-month release cadence gives implementers a regular planning horizon. Eight-month cycles allow roadmap planning to overlap stabilization, so one release can finish while priorities for the next are prepared. Expressing every release milestone in months makes the timeline easier to compare, while the published calendar provides exact deadlines.

Delaying releases for unfinished proposals would make the next release harder to plan. Deferring scope instead gives unfinished work another opportunity without treating a missed deadline as rejection.

### Review Capacity and Sponsorship

WG review brings domain feedback and prototypes into proposals before they consume CM agenda time. A public queue makes priorities and deferrals visible. Applying the same CM window to every SEP type simplifies scheduling, although it can delay process and extension proposals that are ready outside the window. Continuous WG development and optional pre-review help contributors prepare for the next opportunity.

Sponsorship by the Core Maintainer group provides a direct path for process changes, proposals spanning multiple groups, and topics without an established WG. Consultation with relevant WGs preserves domain feedback, and the same review and acceptance requirements apply to both paths. The named sponsor preserves accountability for status and implementation duties.

### Readiness Before Stabilization

Requiring Final, merged SEPs at soft freeze gives SDK maintainers a concrete specification to implement and test. Allowing merely accepted designs to enter stabilization would leave specification text or conformance work competing with bug fixes. Early SDK implementation reduces that risk without making every SDK implementation a condition of SEP finalization.

### Recorded Votes and Emergency Review

A seven-day vote allows participation across time zones and gives absent meeting attendees a defined opportunity to vote. Requiring a majority of the eligible group avoids acceptance based on a small meeting turnout, at the cost of needing enough participation before each deadline.

Full Core Maintainer votes keep changes to frozen release scope accountable to the group.

### Rotation and Transition

Serving as secondary prepares a release manager to lead the next cycle. Naming responsibility for each overlapping cycle avoids an ambiguous handoff. Moving the upcoming target to late March 2027 creates time to introduce the calendar and readiness milestones while crediting planning already performed.

## Backward Compatibility

This SEP changes contribution and release processes. It introduces no protocol messages, schema changes, version-negotiation changes, or new requirements for deployed clients and servers. Existing date-based specification versions remain valid.

WG-sponsored proposals gain a group approval stage, while proposals sponsored by the Core Maintainer group may proceed directly to upstream submission. Both paths use a seasonal CM review window. Existing proposal history and acceptance decisions are preserved as described in the transition procedure. This SEP updates the sponsorship and scheduling portions of SEP-1850 while retaining canonical upstream PRs, PR-based numbering, sponsor-managed statuses, and existing finalization requirements.

SDK beta and stable milestones make release expectations explicit while preserving tier assignment procedures and the existing exclusion of experimental features and extensions from mandatory tier coverage. Final SEPs remain historical records; process adoption updates the current contributor guidance rather than rewriting those records.

## Security Implications

No new protocol attack surface, authentication behavior, or handling of user data is introduced. A fixed calendar must still allow critical security corrections during freezes. The emergency process requires a full Core Maintainer vote, implementation review, and relevant validation while preserving coordinated disclosure. Public queue entries and release notes must not disclose embargoed vulnerability details prematurely.

## Reference Implementation

For this Process SEP, implementation consists of contributor documentation and operational setup. The work required before Final status is:

1. Update the current SEP guidelines and WG guidance to explain sponsorship, upstream submission, review scheduling, voting, and transition handling.
2. Publish release-cycle documentation and the first calendar, including exact UTC deadlines and review meetings.
3. Set up the public [SEP review queue](https://voting.modelcontextprotocol.io/p/seps), publish the SDK readiness summary, assign their maintainers, and record the initial release-manager appointments.
4. Publish a release checklist covering freeze scope, emergency approvals, SDK milestones, publication, and handoff.

Link the documentation changes, calendar, queue, and assignments here as they become available. Process SEPs are exempt from protocol conformance-test requirements; existing release tooling can continue to perform publication.