# SEP-3415: Events Extension
Source: https://modelcontextprotocol.io/seps/3415-events-extension

Events Extension

Final

Extensions Track

> [!NOTE]
>
> This SEP has reached Final status and is preserved as a historical record of
> the design as accepted. Changes made to the protocol after finalization are
> not reflected here. Refer to the [current
> specification](/specification/latest) and its changelog for authoritative
> requirements.

| Field | Value |
| - | - |
| **SEP** | 3415 |
| **Title** | Events Extension |
| **Status** | Final |
| **Type** | Extensions Track |
| **Created** | 2026-10-05 |
| **Author(s)** | Peter Alexander ([@poita](https://github.com/poita)) |
| **Sponsor** | Peter Alexander ([@poita](https://github.com/poita)) |
| **PR** | [#3415](https://github.com/modelcontextprotocol/modelcontextprotocol/pull/3415) |

***

## Abstract

This SEP defines Events, an extension that lets an MCP client subscribe to things that happen in an upstream system, such as a Slack message, a GitHub push or a PagerDuty incident, and have an agent react when they occur without the user being present.

A server lists its event types with `events/list`. Each event type has a name, an `inputSchema` for subscription arguments, a `payloadSchema`, and the delivery modes it supports. A client subscribes with `(name, arguments)` and receives event occurrences of the form `{eventId, name, timestamp, data, cursor}`.

There are three delivery modes, advertised per event type, and none is mandatory. Poll (`events/poll`) is request/response. Push (`events/stream`) is a long-lived request that delivers events as notifications. Webhook (`events/subscribe`) registers an `https` callback URL, and the server POSTs signed events to it under a TTL that the client refreshes. An opaque, server-defined cursor lets a client resume after a disconnect. Replay is optional per event type, and `truncated: true` signals that events were skipped.

The client owns the canonical list of subscriptions. Authorization uses the same MCP principal as tools, and event payloads are untrusted data, like tool results.

## Motivation

MCP is request-driven: a user or a model asks, and a server answers. Agents increasingly need to act on things that happen when nobody is asking, such as a new email, a push to a repository or a production incident. Today a client learns about server-side changes only by polling or by holding a connection open, and there is no standard way for a server to say what can be watched, with which parameters, and what will be delivered.

The notifications MCP already has do not cover this.

* **They are content-addressed and carry no parameters.** `notifications/resources/updated` says that a URI changed, and the `list_changed` family says that a list changed. Neither can express "a P1 incident was created for service X", because there are no subscription arguments, no payload schema and no payload.
* **They need a live connection.** They are delivered only on an open `subscriptions/listen` stream. A client that is not connected receives nothing, and there is no way to deliver to a client that cannot hold a stream open.
* **They cannot be resumed.** There is no cursor, so whatever happens during a disconnect is lost, and the client cannot tell that it missed anything.

The deployments that need events are also disjoint. A stateless or serverless server cannot hold a connection per subscriber. A client behind NAT has no public endpoint to receive a callback. A battery- or cost-sensitive client should not poll. A single delivery mechanism strands at least one of these, which is why this extension defines three (see [Rationale](#rationale)).

[SEP-1686](./1686-tasks.md) listed webhook-style completion notifications as a future consideration for Tasks. The Triggers & Events Working Group, now the [Tasks and Events Working Group](https://modelcontextprotocol.io/community/working-groups/tasks-events), was chartered to define that mechanism in general form: how a server tells a client that something happened, with a defined subscription lifecycle, delivery semantics and ordering guarantees that hold across transports. This SEP is that definition.

## Specification

This extension is defined for protocol revision `2026-07-28` and later. It relies on per-request client capabilities, `server/discover` and `subscriptions/listen`, which earlier revisions do not have.

Two conventions apply throughout:

* Every result this extension defines is a standard `Result` and carries `resultType: "complete"`.
* Error codes are referred to by name. [Error Handling](#error-handling) gives the numeric codes.

### Extension Identifier

This extension is identified as `io.modelcontextprotocol/events`.

### Working Group and Extension Maintainers

The extension is owned by the [Tasks and Events Working Group](https://modelcontextprotocol.io/community/working-groups/tasks-events). Its Extension Maintainers are the Working Group leads, currently Clare Liguori (@clareliguori), Peter Alexander (@poita), Luca Chang (@LucaButBoring) and Caitie McCaffrey (@CaitieM20).

The extension is incubated in [`experimental-ext-triggers-events`](https://github.com/modelcontextprotocol/experimental-ext-triggers-events). The specification is published in the official extension repository [`ext-events`](https://github.com/modelcontextprotocol/ext-events), under `specification/beta/events/`, as [SEP-2133](./2133-extensions.md) and [SEP-3392](./3392-extension-lifecycle.md) describe.

### Capability Negotiation

Events is declared through [Extension Negotiation](https://modelcontextprotocol.io/specification/2026-07-28/basic/versioning#extension-negotiation): the identifier appears as a key in the `extensions` field of capabilities, mapped to the extension's settings object.

A server advertises event support in the capabilities it returns from `server/discover`:

```jsonc theme={null}
{
  "result": {
    // Other response fields...
    "capabilities": {
      "extensions": {
        "io.modelcontextprotocol/events": {
          "listChanged": true,
        },
      },
    },
  },
}
```

The server's settings object has one member: `listChanged` (boolean, optional, default `false`), which says whether the server sends `notifications/events/list_changed` (see [Dynamic event types](#dynamic-event-types)). An empty settings object declares event support with no list-change notifications.

A client MAY declare the same identifier with an empty settings object, in its per-request capabilities, to indicate that it understands the extension:

```jsonc theme={null}
{
  // Other request fields...
  "params": {
    "_meta": {
      "io.modelcontextprotocol/clientCapabilities": {
        "extensions": {
          "io.modelcontextprotocol/events": {},
        },
      },
    },
  },
}
```

**Fallback.** All `events/*` requests are client-initiated. A client MUST NOT send them to a server that has not advertised the extension, and a server that does not offer it answers any `events/*` request with `-32601` (Method not found). The only message this extension adds outside an `events/*` request is `notifications/events/list_changed`, which a client receives only if it opts in on a `subscriptions/listen` stream. Neither party changes its core protocol behavior when the other does not support Events.

### Delivery Modes

There are three delivery modes, with different subscription mechanisms. An event type advertises any non-empty subset of them.

* **Poll.** The client calls `events/poll` with the event name, arguments and cursor. There is no separate subscribe step: the first poll with a `null` cursor bootstraps the subscription. The server holds no protocol-required state.
* **Push.** The client opens a long-lived `events/stream` request per subscription. The server delivers events on the request's response stream (Streamable HTTP) or as notifications on stdout (stdio). Closing or cancelling the request ends the subscription. Server state is scoped to the lifetime of the request.
* **Webhook.** The client calls `events/subscribe` to register a callback URL, and the server POSTs events to that URL as they occur. The subscription has a TTL negotiated at subscribe time: the client suggests a lifetime and the server grants one, possibly with no expiry (see [Subscription TTL](#subscription-ttl)). Unless it was granted no expiry, the client refreshes by calling `events/subscribe` again before the TTL expires. If it stops, the subscription expires and the server reclaims its resources. Webhook is designed for remote servers where a long-lived connection is impractical.

The client SDK chooses the mode and runs the loop. The model sees only the events that arrive.

### Listing Available Events

#### Request: `events/list`

```jsonc theme={null}
// params (optional)
{ "cursor": "..." } // pagination
```

#### Response

```jsonc theme={null}
{
  "resultType": "complete",
  "events": [
    {
      "name": "email.received",
      "description": "Fires when a new email arrives in the inbox",
      "delivery": ["poll"],
      "inputSchema": {
        "type": "object",
        "properties": {
          "from": {
            "type": "string",
            "description": "Glob pattern for sender address",
          },
          "subject_contains": { "type": "string" },
          "redact_pii": {
            "type": "boolean",
            "default": false,
            "description": "Strip PII from event payloads",
          },
          "include_body_preview": {
            "type": "boolean",
            "default": true,
            "description": "Include a snippet of the email body",
          },
        },
      },
      "payloadSchema": {
        "type": "object",
        "properties": {
          "messageId": { "type": "string" },
          "from": { "type": "string" },
          "subject": { "type": "string" },
          "receivedAt": { "type": "string", "format": "date-time" },
        },
      },
    },
    {
      "name": "incident.created",
      "description": "Fires when a new PagerDuty incident is created",
      "delivery": ["webhook", "push", "poll"],
      "inputSchema": {
        "type": "object",
        "properties": {
          "severity": { "type": "string", "enum": ["P1", "P2", "P3", "P4"] },
          "service": { "type": "string" },
          "deduplicate_window_seconds": {
            "type": "integer",
            "default": 0,
            "description": "Suppress duplicate alerts within this window",
          },
        },
      },
      "payloadSchema": { "...": "..." },
      "_meta": { "...": "..." }, // optional; same semantics as on Tool/Resource/Prompt
    },
  ],
  "nextCursor": "...", // present when more pages are available; same semantics as tools/list
}
```

* `delivery` lists the delivery modes the event type supports. It is any non-empty subset of `"poll"`, `"push"` and `"webhook"`. No mode is mandatory. A client that cannot use any of the listed modes cannot subscribe to the event type.
* `inputSchema` is a JSON Schema for valid subscription arguments. Arguments may be filters (which narrow the event stream), transforms (which modify payloads) or other server-defined configuration. This mirrors the `inputSchema`/`arguments` pairing on tools. As on tools, a property MAY carry an `x-mcp-header` annotation, which mirrors that argument into an HTTP header (see [Custom headers from subscription arguments](#custom-headers-from-subscription-arguments)).
* `payloadSchema` is a JSON Schema for `data` in delivered events.

**Schema evolution.** A subscription can outlive the `events/list` response it was created from. Servers SHOULD therefore evolve an event type's `inputSchema` and `payloadSchema` additively for the lifetime of its `name`:

* New optional fields MAY be added.
* Existing fields SHOULD NOT be removed, renamed or retyped.
* Enums SHOULD NOT be narrowed.
* `inputSchema` SHOULD NOT be tightened so that previously accepted `arguments` become invalid. A webhook refresh re-sends them, and would fail with `InvalidParams`.

A breaking change SHOULD instead be published under a new event name and served alongside the old one for a migration period, after which the old name is removed (see [Event type removal and breaking changes](#event-type-removal-and-breaking-changes)).

#### Dynamic event types

If the set of available event types changes at runtime, or the descriptor of any of them changes (`description`, `delivery`, `inputSchema`, `payloadSchema`), a server that declared `listChanged: true` sends `notifications/events/list_changed`. Examples are a plugin being loaded, a data source being connected, or a schema gaining a field. The client SHOULD call `events/list` again to refresh its registry of event types. This is consistent with `notifications/tools/list_changed` and `notifications/resources/list_changed`.

Like the core `list_changed` notifications, it is delivered only on a `subscriptions/listen` stream, and only when the client opted in. This extension adds one field to the `notifications` filter of `subscriptions/listen`:

```typescript theme={null}
export interface SubscriptionFilter {
  // Other existing fields...
  /**
   * If true, receive notifications/events/list_changed.
   */
  eventsListChanged?: boolean;
}
```

The server echoes `eventsListChanged` in `notifications/subscriptions/acknowledged` if it agrees to honor it. A server that did not declare `listChanged: true` omits it from the acknowledged filter.

#### Event type removal and breaking changes

When a server stops offering an event type, or changes its `inputSchema` or `payloadSchema` incompatibly in place (contrary to *Schema evolution* above), existing subscriptions to that name no longer hold a valid contract. The server SHOULD end them with each mode's termination signal (see [Subscription Termination](#subscription-termination)): `notifications/events/terminated` on push streams, and a `terminated` envelope to webhook subscriptions.

The `error` is:

* `NotFound` with `data: {"kind": "event"}` when the type was removed.
* `Unsupported` with `data: {"feature": "payloadSchema" | "inputSchema", "reason": "schema_changed"}` when it was changed in place.

It is not `Forbidden`, because the principal's access is unchanged. The client SDK therefore fetches `events/list` again and resubscribes against the current descriptor, and does not treat the termination as an authorization failure. Purely additive changes MUST NOT terminate subscriptions.

Poll holds no server-side subscription to terminate. A poll against a removed name already returns `NotFound`. For an in-place change, a server that wants to force rediscovery MAY mint cursors that encode a schema epoch and answer a stale one with the same `Unsupported` error. Otherwise poll clients pick up the change on their next `events/list`.

### Event Occurrences

Each entry in a poll result's `events[]`, the params of `notifications/events/event`, and the body of a webhook event delivery is an `EventOccurrence`. Push notifications additionally carry the stream's subscription ID in `_meta` (see [Push-Based Delivery](#push-based-delivery)). Webhook delivery also sends control bodies that are not events (see [Non-event webhook bodies](#non-event-webhook-bodies)).

| Field | Type | Required | Description |
| - | - | - | - |
| `eventId` | string | yes | Stable identifier of the upstream event, for deduplication within a subscription. |
| `name` | string | yes | Event type name. |
| `timestamp` | string (ISO 8601) | yes | When the event occurred. |
| `data` | object | yes | Payload that conforms to the event type's `payloadSchema`. |
| `cursor` | string \| null | no | Subscription position after this event. Push and webhook only; poll carries the cursor at the response level. `null` when the event type does not support replay (see [Cursor Lifecycle](#cursor-lifecycle)). |
| `_meta` | object | no | Reserved for protocol and extension metadata, consistent with `_meta` on other MCP types. Not governed by `payloadSchema`. |

`eventId` identifies the upstream event and enables client-side deduplication within a subscription, for example across polls after a crash and restart. It is assigned by the server. When the upstream source provides a stable event identifier (a Stripe `evt_*`, a GitHub delivery GUID, a Kafka offset, a Gmail message ID), the server SHOULD use that value as `eventId`. The same upstream event surfaced by more than one path, such as a webhook emit and a poll backfill, then carries the same `eventId`, and deduplication works. Deduplication is scoped to a subscription (its `name` and `arguments`), whichever delivery mode carries it. One upstream event can match several subscriptions, such as "messages in this channel" and "messages from this person", and then arrives on each with the same `eventId`. Each subscription receives it: the same `eventId` on two different subscriptions is not a duplicate. A server SDK generates an `eventId` only when the author supplies none.

### Poll-Based Delivery

The client SDK calls `events/poll` at the interval the server recommends. This is a protocol-level operation, not an LLM tool call.

```mermaid theme={null}
sequenceDiagram
    autonumber
    participant SDK as Client SDK
    participant Server as MCP Server

    loop every nextPollMs
        SDK->>Server: events/poll {name, arguments, cursor}
        Server-->>SDK: {events[], cursor, truncated, hasMore, nextPollMs}
    end
    Note over SDK: LLM invoked only when<br/>events[] is non-empty
```

#### Request: `events/poll`

Each `events/poll` request carries one subscription. A client with several subscriptions runs one poll loop per subscription.

```jsonc theme={null}
{
  "name": "email.received",
  "arguments": {
    "from": "*@anthropic.com",
    "redact_pii": true,
  },
  "cursor": null, // null = start from now
  "maxAgeMs": 300000, // optional; do not replay events older than this many milliseconds (see Cursor Lifecycle)
  "maxEvents": 50, // optional; cap events returned
}
```

#### Response

```jsonc theme={null}
{
  "resultType": "complete",
  "events": [
    {
      "eventId": "evt_001",
      "name": "email.received",
      "timestamp": "2026-02-19T15:30:00Z",
      "data": {
        "messageId": "msg_xyz",
        "from": "dsp@anthropic.com",
        "subject": "MCP spec review",
        "receivedAt": "2026-02-19T15:29:58Z",
      },
    },
  ],
  "cursor": "historyId_99842",
  "truncated": false,
  "hasMore": false,
  "nextPollMs": 30000,
}
```

* `cursor` is opaque to the client. The client stores it and passes it back on the next poll. In the request, `null` means "start from now": the server returns no events and a fresh cursor for later polls. In the response, the server MAY return `cursor: null` for an event type that does not support replay. The client then has nothing to persist and always polls with `null` (see [Cursor Lifecycle](#cursor-lifecycle)).
* `maxEvents` is an optional cap on the number of events returned. If more events are available than the cap, the server returns a partial batch with an intermediate cursor and sets `hasMore: true`. If it is omitted, the server uses its own default.
* `hasMore` says whether more events are available beyond the returned batch. When it is `true`, the client SHOULD poll again immediately with the updated cursor, ignoring `nextPollMs`, to drain the backlog. When it is `false`, the client waits `nextPollMs` before the next poll.
* `nextPollMs` lets the server adjust polling frequency, for example to back off when it is rate-limited upstream or to speed up when it sees activity. It is ignored when `hasMore` is `true`. It is a recommendation: a client MAY poll less often, for example because of its own scheduling limits. Polls carry no server state, so the only risk of polling slowly is a cursor that falls outside the upstream's retention window, which the server reports with `truncated: true`. Clients SHOULD apply a configurable floor (default 1000 ms) so that a misbehaving server cannot induce a tight loop.
* An empty `events` array means nothing happened. This is the common case and should be cheap.
* The server holds no protocol-required state per client. Each poll request is self-contained: the client provides the event name, arguments and cursor, and the server does not need to remember earlier polls to answer it. A server SDK MAY hold ephemeral derived state, such as a poll-lease table to drive lifecycle hooks, or a ring buffer of recent events for emit-only event types. Neither is required to answer a poll, both can be rebuilt, and neither is owed to any particular client (see [Appendix A](#appendix-a-sdk-guidance-non-normative)).
* Errors (`NotFound`, `Forbidden`, `InvalidParams`, `Unsupported`) are returned as a standard JSON-RPC error response. There is no partial-success model, because each request carries one subscription.

### Push-Based Delivery

Push delivery uses a long-lived `events/stream` request, one per subscription. The client opens a stream for each subscription, and the server delivers events as they occur. The request is a standard JSON-RPC request with an `id`. The `id` enables cancellation with `notifications/cancelled`, and is echoed in `_meta` on every `notifications/events/*` message for this stream, so that a client can demultiplex concurrent streams on stdio.

The stream follows the same conventions as the core `subscriptions/listen` stream: a confirmation notification comes first, every notification carries the subscription ID in `_meta`, and an empty result closes the stream gracefully. The mechanism differs by transport:

* **Streamable HTTP.** The `events/stream` request is a POST that returns an SSE response stream. The client cancels by aborting the request stream (TCP close on HTTP/1.1, `RST_STREAM` on HTTP/2). No explicit cancellation message is needed.
* **stdio.** The `events/stream` request is written to stdin, and the server delivers events as JSON-RPC notifications on stdout. There is no connection to close, so the client cancels by sending `notifications/cancelled` with the request's `id`.

The stream is logical: the sequence of messages tagged with this subscription's ID. On stdio it shares stdout with all other server messages. The stream carries only this subscription's `notifications/events/*` messages. It is not a general server-to-client channel. Other notifications (`notifications/tools/list_changed`, `notifications/resources/updated`, progress, logging) continue to use the mechanisms the core protocol provides, and are unaffected by this extension.

```mermaid theme={null}
sequenceDiagram
    autonumber
    participant SDK as Client SDK
    participant Server as MCP Server

    SDK->>Server: events/stream {name, arguments, cursor}
    activate Server
    Server-->>SDK: notifications/events/active {cursor, truncated, heartbeatMs, _meta.subscriptionId}
    loop as events occur
        Server-->>SDK: notifications/events/event {eventId, name, timestamp, data, cursor, _meta.subscriptionId}
    end
    SDK->>Server: notifications/cancelled {requestId} (stdio)<br/>or connection close (Streamable HTTP)
    Server-->>SDK: StreamEventsResult (final frame)
    deactivate Server
```

#### Request: `events/stream`

```jsonc theme={null}
// Streamable HTTP: POST to the MCP endpoint
// stdio: written to stdin
{
  "jsonrpc": "2.0",
  "method": "events/stream",
  "id": 1,
  "params": {
    "name": "email.received",
    "arguments": { "from": "*@anthropic.com", "redact_pii": true },
    "cursor": null,
    "maxAgeMs": 300000,
    "heartbeatMs": 15000, // optional; suggested heartbeat interval (see Lifecycle)
  },
}
```

#### Event delivery

If the subscription is invalid (`NotFound`, `Forbidden`, `InvalidParams`, `Unsupported`), the server responds immediately with a JSON-RPC error and no stream is opened. Otherwise the server confirms the subscription with `notifications/events/active`, which carries the granted heartbeat interval, and then delivers events as notifications.

Every `notifications/events/*` message carries the JSON-RPC `id` of the parent `events/stream` request in `params._meta["io.modelcontextprotocol/subscriptionId"]`, the correlation key the core protocol defines for subscription streams. A client with several concurrent streams, especially on stdio where they all share one stdout, uses it to route notifications to the right stream.

```jsonc theme={null}
// Confirmation
{"jsonrpc":"2.0","method":"notifications/events/active","params":{"cursor":"historyId_99840","truncated":false,"heartbeatMs":15000,"_meta":{"io.modelcontextprotocol/subscriptionId":1}}}

// Events as they occur
{"jsonrpc":"2.0","method":"notifications/events/event","params":{"eventId":"evt_001","name":"email.received","timestamp":"2026-02-19T15:30:00Z","data":{"messageId":"msg_xyz","from":"dsp@anthropic.com","subject":"MCP spec review"},"cursor":"historyId_99842","_meta":{"io.modelcontextprotocol/subscriptionId":1}}}

// Transient per-occurrence error (stream stays open)
{"jsonrpc":"2.0","method":"notifications/events/error","params":{"error":{"code":-32603,"message":"UpstreamError","data":{"reason":"Gmail API 503"}},"_meta":{"io.modelcontextprotocol/subscriptionId":1}}}

// Final frame when the server closes the stream (StreamEventsResult)
{"jsonrpc":"2.0","id":1,"result":{"resultType":"complete","_meta":{"io.modelcontextprotocol/subscriptionId":1}}}
```

`notifications/events/error` reports a recoverable failure, such as a single failed upstream fetch. The subscription stays active, and the server retries and resumes. Only `notifications/events/terminated` ends the subscription (see [Subscription Termination](#subscription-termination)).

A gap, such as a cursor that fell outside the upstream's retention window, is not an error. The server sends a fresh `notifications/events/active` with `truncated: true` and a new cursor, and continues delivering (see [Cursor Lifecycle](#cursor-lifecycle)).

On Streamable HTTP, notifications are SSE `data:` frames. When the server ends the stream it sends the `StreamEventsResult` as the final `data:` frame. When the client ends it by aborting the request stream, no result can be sent. On stdio, notifications are newline-delimited JSON messages on stdout.

#### Lifecycle

* **Stream termination.** The `StreamEventsResult` is an empty result that carries only `resultType` and the subscription ID in `_meta`, mirroring `SubscriptionsListenResult`. It carries no information. It satisfies the JSON-RPC requirement that every request gets a response, and all meaningful content is in the notifications before it. It is sent whenever the server can write a final frame: on Streamable HTTP only when the server initiates the close, and on stdio at the server's discretion. Clients MUST NOT depend on receiving it.
* **Heartbeat.** The server MUST send periodic keepalive messages on the push stream, so that the client can tell "nothing to send" from "the connection is dead". The heartbeat is `{"jsonrpc":"2.0","method":"notifications/events/heartbeat","params":{"cursor":"historyId_99850","_meta":{"io.modelcontextprotocol/subscriptionId":1}}}`. `cursor` is the position the server has checked up to, so the client's persisted cursor advances even when no events match (see [Cursor Lifecycle](#cursor-lifecycle)). It is `null` for event types that do not support replay. On Streamable HTTP the heartbeat is an SSE `data:` frame. The SSE comment form (`: keepalive`) is not used, because it cannot carry cursor state. The heartbeat also lets the server notice a client that has gone away, because a write to a dead connection fails, and release the subscription and any upstream resources behind it.
* **Heartbeat interval.** The client MAY suggest an interval in milliseconds with `heartbeatMs` in the `events/stream` params. The server grants one in `heartbeatMs` on every `notifications/events/active`, and the grant is authoritative. The server honors the suggestion within its own bounds, such as its CPU budget for idle streams or the idle timeout of its load balancer, and otherwise clamps it. Without a suggestion the server chooses, and 30 seconds is the recommended default. Each side SHOULD keep the interval below the idle timeouts of the intermediaries it knows about, such as the server's load balancer or the client's egress proxy, which commonly close idle connections after 60 to 100 seconds. The server sends a heartbeat whenever `heartbeatMs` passes without any other message on the stream. Clients SHOULD NOT apply their default request timeout to `events/stream`: the heartbeat is the liveness signal. A client that has received no message on the stream for three times the granted `heartbeatMs`, counted from `notifications/events/active`, SHOULD treat the stream as dead and reconnect with its cursor. On stdio, the client detects a dead server by end of file on stdout, so the heartbeat only advances the cursor, and a server MAY grant a longer interval there.
* **Cancellation.** On Streamable HTTP, the client aborts the request stream. On stdio, the client sends `notifications/cancelled` with the `requestId` of the `events/stream` request. In both cases the server MUST stop delivering events and release the associated resources. On stdio, the server MAY then send the `StreamEventsResult`. The core protocol says servers SHOULD NOT respond to cancelled requests, so omitting it is the expected behavior. On Streamable HTTP, the abort is the terminal signal and no result is sent.
* **Concurrent streams.** A client MAY hold several concurrent `events/stream` requests open, one per subscription. To add a subscription it opens another stream, and to remove one it cancels only that stream. On HTTP/1.1 each stream consumes a TCP connection, so a client with many subscriptions effectively depends on HTTP/2 multiplexing. On stdio, concurrent streams share stdout and are demultiplexed by `_meta["io.modelcontextprotocol/subscriptionId"]`. Server SDKs MUST exempt `events/stream` from any general cap on concurrent requests, because each push subscription is a long-lived request that does not complete until it is cancelled.
* **Reconnection after failure.** If the connection drops (HTTP) or the server stops sending (stdio), the client sends a new `events/stream` with the same subscription and its last known cursor. Clients SHOULD wait a random jitter before reconnecting, so that a server restart does not bring every client back at the same moment.

#### Cursor advancement

Each event notification on the push stream includes a `cursor` field, which is the subscription's position after this event. The client tracks the latest cursor per subscription for use when it reconnects. The server MAY send `cursor: null` for event types that do not support replay (see [Cursor Lifecycle](#cursor-lifecycle)).

### Webhook-Based Delivery

Webhook delivery is for remote MCP servers where a long-lived connection (push) or frequent polling is impractical. The server POSTs events to a callback URL that the client provides. Webhook subscriptions are TTL-scoped: the client suggests a lifetime, the server grants one, and the subscription expires if the client stops refreshing before the granted expiry. The TTL is the server's resource-control knob. Short grants keep subscriptions as in-memory soft state that expiry cleans up. Long or no-expiry grants shift the durability and cleanup burden onto the server (see [Subscription TTL](#subscription-ttl)).

The callback URL does not need to be the client itself. A common deployment is a forward proxy that receives webhooks and serves events to clients by poll or push:

```
Upstream → MCP Server → webhook POST → Forward Proxy ← Client (poll or push)
```

```mermaid theme={null}
sequenceDiagram
    autonumber
    participant SDK as Client SDK
    participant Server as MCP Server
    participant Hook as Webhook Endpoint

    SDK->>Server: events/subscribe {name, arguments, delivery: {url, secret}, cursor, ttlMs}
    Server-->>SDK: {id, refreshBefore, cursor, truncated}
    loop as events occur
        Server->>Hook: POST {eventId, name, timestamp, data, cursor} + Standard Webhooks signature
        Hook-->>Server: 200 OK
        Hook--)SDK: deliver event (implementation-defined,<br/>e.g. forward proxy → poll/push)
    end
    loop before each refreshBefore
        SDK->>Server: events/subscribe (same key, refreshes TTL)
        Server-->>SDK: {refreshBefore', cursor, deliveryStatus}
    end
    opt explicit teardown (else: stop refreshing → TTL expiry)
        SDK->>Server: events/unsubscribe {name, arguments, delivery: {url}}
        Server-->>SDK: (ack)
    end
```

#### Subscribing: `events/subscribe`

Unlike poll and push, webhook delivery needs an explicit subscribe step, because the server has to know where to POST events. `events/subscribe` is idempotent: calling it again with the same subscription key (see [Subscription identity](#subscription-identity)) refreshes the TTL and updates the mutable fields. This is how clients keep subscriptions alive.

```jsonc theme={null}
{
  "jsonrpc": "2.0",
  "method": "events/subscribe",
  "id": 2,
  "params": {
    "name": "incident.created",
    "arguments": { "severity": "P1" },
    "delivery": {
      "mode": "webhook",
      "url": "https://proxy.example.com/hooks/client123",
      "secret": "whsec_<base64-of-24-to-64-random-bytes>",
    },
    "cursor": null,
    "maxAgeMs": 300000,
    "ttlMs": 3600000, // suggested TTL; omit = server default, null = request no expiry (see Subscription TTL)
  },
}
```

```jsonc theme={null}
// Response
{
  "resultType": "complete",
  "id": "sub_a3f1c8e2b0d49f7e", // server-derived; stable for this (principal, url, name, arguments)
  "refreshBefore": "2026-02-19T16:30:00Z", // authoritative grant; SHOULD be ≤ the suggested ttlMs; null = no expiry
  "cursor": "cursor_start_001", // safe-to-persist watermark; advances the client's cursor even if no events arrive before the next refresh
  "truncated": false, // true if delivery started later than the supplied cursor
}
```

* `events/subscribe` is used only for webhook delivery. Poll and push do not need it.
* `delivery.secret` is REQUIRED. The client supplies the HMAC signing secret, and the server never generates one. The value MUST be a Standard Webhooks symmetric secret: the literal prefix `whsec_` followed by the base64 encoding of 24 to 64 random bytes. Servers MUST reject other values with `InvalidParams`. Client SDKs SHOULD generate the secret for the application, and SHOULD NOT expose an interface that encourages hand-picked values.
* `id` (response only) is a server-derived handle for the subscription, deterministic over `(principal, delivery.url, name, arguments)`. The server returns it so that the receiver can route deliveries: it appears in the `X-MCP-Subscription-Id` header on every POST. It is stable across refreshes and server restarts. The client does not generate or send it.
* `cursor` (request) tells the server where to begin delivery. `null` means "start from now". A non-null value requests replay from that position, and is honored when the event type is backed by a durable upstream. The cursor is owned by the client. The server does not persist a cursor position per subscription across restarts. It computes a safe-to-persist watermark, includes it in each delivered payload (see [Webhook event delivery](#webhook-event-delivery)), and returns the same watermark in each subscribe or refresh response, so the client's cursor advances during quiet periods. Both sources carry the same semantics, so the client persists whichever it received most recently and supplies it on every refresh. If the subscription is live, the supplied cursor is at or behind the server's in-flight position, and the server treats it as a no-op: delivery continues uninterrupted. If the subscription has lapsed or the server has restarted, the cursor becomes the replay point. Clients therefore follow a single rule, which is to always pass the last persisted cursor, and the server is idempotent under it.
* `cursor` (response) is the same safe-to-persist watermark that the server includes in delivery payloads: a position at or before which everything has been acknowledged or abandoned. Returning it here lets the client's cursor advance during quiet periods when no event POSTs arrive. Without it, a long quiet stretch could leave the client holding a cursor older than the upstream's retention window. When deliveries are in flight, the response cursor is at or behind the upstream head and does not advance past unacknowledged events, so persisting it never skips anything. It is `null` for event types that do not support replay.
* `ttlMs` (request, optional) is the client's suggested lifetime. `refreshBefore` (response, always present, nullable) is the server's authoritative grant: an ISO 8601 timestamp for when the subscription expires, or `null` for no expiry. Unless it was granted no expiry, the client MUST call `events/subscribe` again with the same subscription key before `refreshBefore` to keep the subscription alive. The server grants a TTL again on each refresh. See [Subscription TTL](#subscription-ttl).
* `events/subscribe` is idempotent within the caller's subscription scope. If a subscription with the same scoped key exists, the server resets the TTL and updates the mutable fields in place. If the subscription has expired, or the server has restarted and lost it, the server creates a fresh subscription using the supplied cursor.
* The server holds subscription state (event name, arguments, callback URL, secret, derived `id`) with a TTL per subscription. How durably it holds that state is its own choice, coupled to the TTLs it grants. A server that grants short TTLs can keep everything in memory. If it restarts, clients resubscribe on their next refresh cycle. For event types backed by a durable upstream, the client's persisted cursor recovers events that occurred during the gap. Emit-only event types lose them (see [Appendix A](#appendix-a-sdk-guidance-non-normative)). A server that grants long or no-expiry TTLs MUST retain subscriptions for the lifetime it granted, including across restarts.

#### Subscription TTL

Every webhook subscription has a lifetime negotiated at subscribe time. The client suggests, the server decides, and the server's answer is authoritative.

* `ttlMs` (request, optional, nullable integer) is the client's suggested lifetime in milliseconds. The client knows best how long it is likely to be around. A short-lived session should suggest minutes. A long-lived tenant that holds many subscriptions can suggest days or more, so that it is not forced to refresh on a cadence the server invented. Omitting the field means "server default". An explicit `ttlMs: null` requests a subscription with **no expiry**.
* `refreshBefore` (response) is the grant. It SHOULD be less than or equal to the suggestion. The client asked for what it can commit to refreshing, and a longer grant risks the server delivering to an endpoint past the client's expected lifetime. The one sanctioned exception is a server-side floor: a server MAY clamp an impractically short suggestion up to its minimum TTL, to protect itself from refresh storms. Clamping in either direction announces itself. The client reads the granted `refreshBefore` and schedules its refresh loop from that, so a clamped grant is not an error, and there is no rejection path for TTL values.
* `refreshBefore: null` grants **no expiry**. The subscription persists until `events/unsubscribe` or server-initiated termination. A server MUST NOT return `null` unless the client suggested `ttlMs: null`, because no expiry exceeds every finite suggestion. A server that is unwilling to grant it returns a finite `refreshBefore`, which the client treats like any other grant.

**Recommended grants.** For finite TTLs, grants from a few minutes up to about a day cover most deployments. The trade-off is asymmetric. The cost of a short TTL is refresh traffic, which scales as O(1/TTL) and is negligible at any reasonable value. The clamp-up floor above exists to exclude unreasonable ones. The cost of a long TTL is subscription storage and slower reclamation of abandoned subscriptions, which scales as O(TTL). Refreshing once a day is not a meaningful burden on clients. Beyond a day, the marginal saving in refresh traffic is close to zero while the retention burden keeps growing. A subscription that needs to outlive that is better modelled as an explicit no-expiry request (`ttlMs: null`, with the obligations below) than as a very long finite TTL. This is guidance about sensible defaults and not a ceiling: a client may still suggest more, and a server MAY honor it. Servers that expect only short-lived subscribers, such as a coding agent following a single CI run, can reasonably cap grants at minutes to an hour.

**TTL is the server's resource-control knob.** A server that wants refresh-driven cleanup and in-memory soft state grants short TTLs. A server that grants long TTLs is choosing to hold subscription state for that long, and should hold it durably enough to honor the grant. There is no sharp boundary to defend. A one-year TTL is unlimited in every practical sense, and excluding `null` from the protocol would only invite "999 years". Offering no expiry explicitly lets this specification attach the real obligations to it. A server that grants no expiry accepts that:

* The client is not expected to refresh or unsubscribe, ever. Keeping the subscription alive is now the server's job.
* Restart recovery through the refresh cycle no longer applies. The server MUST persist no-expiry subscriptions across restarts, because a client that never refreshes will never detect or repair one that was silently dropped.
* TTL expiry no longer collects orphans or dead endpoints. The server MAY drop a no-expiry subscription after sustained delivery failure over a server-defined window, and SHOULD attempt a `terminated` envelope when it does.

Even with no expiry, clients SHOULD still call `events/subscribe` and `events/list` occasionally. The refresh response is where the cursor advances during quiet periods, where `deliveryStatus` surfaces delivery problems, and where suspended delivery reactivates (see [Webhook event delivery](#webhook-event-delivery)). A periodic `events/list` bounds how long a descriptor change can go unnoticed by a client with no live connection. The difference is that correctness no longer depends on these calls.

#### Subscription identity

Webhook subscriptions are keyed by a compound **subscription key**, which determines which `events/subscribe` calls refer to the same logical subscription. The server uses the key for idempotent upsert on subscribe, for lookup on unsubscribe, and to isolate tenants from one another.

**Authentication required.** `events/subscribe` and `events/unsubscribe` MUST be called with an authenticated principal. Servers MUST reject calls without an authorized principal with `Forbidden`. Without a principal in the key, the tuple `(delivery.url, name, arguments)` is guessable, and any caller could unsubscribe another tenant or rotate its secret. Unauthenticated MCP servers may offer poll and push, but not webhook.

**Key composition.** The subscription key is `(principal, delivery.url, name, arguments)`. `principal` is the server's canonical identifier for the authenticated subject, such as an OAuth `sub`, an API key ID or a service-account name. `arguments` is compared by canonical-JSON equality. There is no client-generated `id`: a subscription is fully determined by what it listens for, where it delivers and who asked.

All four components are immutable for the subscription's lifetime. A subscribe call with a different value for any of them addresses a different subscription. To change what a subscription listens for or where it delivers, the client calls `events/unsubscribe` for the old one and `events/subscribe` for a new one. This avoids the case where `name` or `arguments` change in place but an upstream listener that the server provisioned stays bound to the old values.

**Derived `id`.** The server computes a deterministic `id` over the key, for example a truncated SHA-256 of the canonical key serialization, and returns it in the subscribe response. It is a routing handle and not a capability. It appears in `X-MCP-Subscription-Id` on every delivery and MAY be logged. Knowing it does not authorize anything.

On an idempotent subscribe against an existing key, the server updates the remaining fields as follows:

| Field | Behavior on an existing subscription |
| - | - |
| `delivery.secret` | Replaced. To rotate, the client supplies a new value on refresh. The server SHOULD dual-sign (Standard Webhooks multi-signature) with the old and new secrets for a short grace window, so that in-flight deliveries verify under either. |
| `cursor` | The server treats the supplied value as the client's last persisted position. If the subscription is live and the cursor is at or behind the current in-flight position, this is a no-op. If the subscription has lapsed or the server restarted, delivery starts or restarts from this position. The server does not store the value beyond initiating delivery. |
| TTL | Granted again. The refresh carries a `ttlMs` suggestion, which may differ, and the server returns a fresh `refreshBefore` under the same rules as the initial subscribe. A client can therefore lengthen or shorten its refresh cadence, or convert a no-expiry subscription back to a finite one by suggesting a finite `ttlMs`. |
| `active` | Set to `true`. A successful refresh is the client's liveness signal. If delivery had been suspended (`active: false` in `deliveryStatus`) because of repeated failures, the server resumes retrying pending events. |

**Cross-tenant isolation.** Because the key includes `principal` and `delivery.url`, two tenants that subscribe to the same `(name, arguments)` get distinct subscriptions. A caller who learns another tenant's derived `id` gains nothing, because `id` is not accepted as input to any method.

#### Webhook event delivery

The server POSTs events to the callback URL as they occur:

```
POST https://proxy.example.com/hooks/client123
Content-Type: application/json
webhook-id: msg_2KWPBgLlAfxdpx2AI54pPJ85f4W
webhook-timestamp: 1739980800
webhook-signature: v1,<base64 HMAC-SHA256(secret, "msg_2KWPBgLlAfxdpx2AI54pPJ85f4W.1739980800." + body)>
X-MCP-Subscription-Id: sub_a3f1c8e2b0d49f7e

{
  "eventId": "evt_789",
  "name": "incident.created",
  "timestamp": "2026-02-19T16:00:00Z",
  "data": {
    "incidentId": "INC-1234",
    "title": "Database connection pool exhausted",
    "severity": "P1"
  },
  "cursor": "cursor_xyz"
}
```

* **Headers.** Deliveries follow the [Standard Webhooks](https://github.com/standard-webhooks/standard-webhooks/blob/main/spec/standard-webhooks.md) signature scheme (see [Signature scheme](#webhook-security)). `X-MCP-Subscription-Id` is an MCP-specific header that carries the subscription `id`, so that the receiver can select the correct secret before it parses the body. The receiver MUST verify the signature before processing, SHOULD reject deliveries whose `webhook-timestamp` is more than 5 minutes old, and SHOULD deduplicate on `webhook-id`, which identifies the delivered message and not the event. Each retry attempt keeps the `webhook-id` and regenerates the timestamp and signature.
* **`eventId`** in the body identifies the upstream event. A receiver that deduplicates by it MUST scope that to the subscription (`X-MCP-Subscription-Id`): the same `eventId` delivered on two subscriptions is two deliveries, and both are processed.
* **`cursor`** in the body is a **safe-to-persist watermark**: a position such that every event at or before it has been acknowledged by the endpoint or abandoned by the server. The server computes it from its in-memory retry queue. It does not include `cursor_N` in event N's payload until the events at positions before N have been acknowledged or given up on. Computing this requires the server to hold, per active subscription, the upstream position and acknowledgement status of in-flight events. This is in-memory, TTL-scoped state that is lost on restart and rebuilt by a client refresh, but it is bookkeeping per subscription that a server SDK has to implement. The client persists every cursor it receives, and the most recently received value is always safe to supply on refresh. The server MAY send `cursor: null` for event types that do not support replay, in which case there is no recovery point to persist. The endpoint MUST make `cursor` and `eventId` available to the consuming client by whatever channel it uses to forward events, because cursor-based recovery on resubscribe depends on the client receiving and persisting the value.
* **Delivery model.** The server retries each event independently, with exponential backoff, on non-`2xx` responses. This matches the dominant webhook convention (Stripe, GitHub, Shopify, the Standard Webhooks specification). Concurrent deliveries and retries may therefore arrive out of order. The receiver uses `webhook-id` to discard retried deliveries, and `timestamp` for ordering if it needs it. Because the payload `cursor` is a watermark and not the event's own position, out-of-order arrival does not cause the client to persist an unsafe cursor. Retries are bounded. Servers SHOULD cap both the attempt count and the elapsed retry window, for example 3 to 5 attempts spread over no more than 10 to 15 minutes, and SHOULD NOT retry indefinitely. Time spent with delivery suspended (see below) pauses the window and does not consume it. An event whose retries are exhausted is abandoned for watermark purposes and, where the upstream is durable, can be recovered by cursor replay. A receiver that intentionally rejects a delivery and does not want it retried, for example because it recognizes the event as stale or already processed, responds `410 Gone`. The server MUST treat `410` as a non-retryable failure for that delivery (like `413`, see [Delivery profile](#webhook-security)), without affecting the subscription itself.
* **Acknowledgement semantics.** A `2xx` response from the webhook endpoint signals that the event has been accepted and the server need not retry it. The endpoint SHOULD NOT return `2xx` until the event has been durably persisted or forwarded. An endpoint that acknowledges an event and then loses it leaves recovery dependent on the client's last persisted cursor, which may predate the lost event. At-least-once delivery in webhook mode holds between server and endpoint. End-to-end delivery to the agent depends on the endpoint honoring this contract. How long the server waits for the response before it treats the attempt as failed (`lastError: "timeout"`) and retries is a server implementation detail and not a protocol parameter. A timeout on the order of 5 seconds is common. Endpoints SHOULD therefore respond quickly: durably accept the event by persisting or enqueueing it, return `2xx`, and do heavier processing asynchronously.
* **Subscribe and delivery race.** Because the secret is supplied by the client, the receiver can verify the very first delivery. There is no window in which a delivery arrives before the receiver knows the secret. A receiver that gets a delivery for an `id` it has not yet been told to route, for example because the subscribe response has not propagated to the gateway, SHOULD return a retryable status (`503` or `425 Too Early`). The server's retry and backoff redelivers once the receiver is ready. `webhook-id` deduplication and cursor replay make this safe. This guidance covers event deliveries and the `gap` and `terminated` envelopes. It does not cover a `verification` envelope, which on a first subscribe always arrives before the receiver has been given the `id` (see [Endpoint verification](#webhook-security)).
* **Suspension.** After repeated failures, at a server-defined threshold, the server MAY suspend delivery (`deliveryStatus.active: false`). As implementation guidance, base suspension on a sustained failure rate over a meaningful sample and not on a fixed failure count. An example is a delivery failure rate above 95% over a rolling 60-minute window with a minimum of 100 delivery attempts. A brief endpoint blip then does not suspend a healthy subscription, and a low-traffic subscription is not suspended on a handful of failures. A later successful refresh reactivates the subscription (sets `active: true`), and the server resumes retrying pending events. If the client never refreshes, the subscription expires at its TTL. A no-expiry subscription has no such backstop: the server MAY drop it after sustained delivery failure, and SHOULD attempt a `terminated` envelope when it does (see [Subscription TTL](#subscription-ttl)).

#### Non-event webhook bodies

In addition to `EventOccurrence` bodies, the server POSTs control envelopes to the callback URL. A body with a top-level `type` field is a control envelope, and a body without one is an `EventOccurrence`. Control envelopes are signed and carry the same headers as event deliveries (the Standard Webhooks headers and `X-MCP-Subscription-Id`). The body carries a `type` discriminator in place of `eventId` and `data`. `webhook-id` for a control envelope is a per-message identifier of the form `msg_<type>_<random>`, so that receivers can deduplicate retries. The endpoint MUST forward `gap` and `terminated` envelopes to the consuming client by the same channel it uses to forward events. A `verification` envelope is consumed by the endpoint itself, which answers it in the HTTP response, and is not forwarded. The client learns the outcome from the `events/subscribe` result.

| `type` | Body | Sent when |
| - | - | - |
| `gap` | `{"type":"gap","cursor":"<fresh>"}` | A gap is detected between refreshes (see [Cursor Lifecycle](#cursor-lifecycle)). The client persists `cursor` and treats it as `truncated: true`. |
| `terminated` | `{"type":"terminated","error":{"code":...,"message":...,"data":...}}` | The subscription has ended, for example because authorization was revoked. The subscription no longer exists on the server. |
| `verification` | `{"type":"verification","challenge":"<nonce>"}` | Sent before the server activates delivery to an unverified `(principal, url)` (see [Endpoint verification](#webhook-security)). The endpoint echoes `challenge` in a `2xx` body to prove intent. The server activates delivery only on a constant-time match. |

#### Webhook delivery status

The `events/subscribe` response MAY include a `deliveryStatus` object when it refreshes an existing subscription. This lets the client detect delivery problems without a separate monitoring channel.

```jsonc theme={null}
// Healthy subscription refresh
{
  "resultType": "complete",
  "id": "sub_a3f1c8e2b0d49f7e",
  "refreshBefore": "2026-02-19T17:00:00Z",
  "cursor": "cursor_xyz",
  "truncated": false,
  "deliveryStatus": {
    "active": true,
    "lastDeliveryAt": "2026-02-19T16:28:00Z",
    "lastError": null,
  },
}
```

```jsonc theme={null}
// Subscription with delivery failures
{
  "resultType": "complete",
  "id": "sub_a3f1c8e2b0d49f7e",
  "refreshBefore": "2026-02-19T17:00:00Z",
  "cursor": "cursor_xyz",
  "truncated": false,
  "deliveryStatus": {
    "active": false,
    "lastDeliveryAt": "2026-02-19T15:45:00Z",
    "lastError": "http_4xx",
    "failedSince": "2026-02-19T15:50:00Z",
  },
}
```

```jsonc theme={null}
// Subscription being actively rate-limited (deliveries delayed, not failing)
{
  "resultType": "complete",
  "id": "sub_a3f1c8e2b0d49f7e",
  "refreshBefore": "2026-02-19T17:00:00Z",
  "cursor": "cursor_xyz",
  "truncated": false,
  "deliveryStatus": {
    "active": true,
    "lastDeliveryAt": "2026-02-19T16:28:00Z",
    "lastError": null,
    "throttled": true,
    "retryAfterMs": 60000,
  },
}
```

`deliveryStatus` is OPTIONAL, and servers MAY omit it entirely. When it is present:

* `active` says whether the server is currently delivering events. `false` means it has suspended retries after repeated failures, and the refresh that returned this status has just reactivated it.
* `lastError` MUST be a server-generated category string, one of `connection_refused`, `timeout`, `tls_error`, `http_4xx`, `http_5xx` or `challenge_failed`. It MUST NOT include raw response bodies, headers or status lines from the endpoint, so that it cannot serve as a response oracle for attacker-chosen URLs. The client can use it to diagnose connectivity or authentication problems with the webhook endpoint. The same categories appear as `data.reason` on a `CallbackEndpointError` returned synchronously from `events/subscribe`.
* `throttled` (optional boolean) distinguishes active rate-limiting from failure-driven suspension. `true` means the server is currently limiting outbound deliveries for this subscription. Deliveries are being delayed and are not failing, so the client should not read reduced traffic as "nothing is happening" or as an endpoint problem.
* `retryAfterMs` (optional integer) accompanies `throttled` as a hint for how long the client should expect throttling to last before normal delivery resumes.

`throttled` and `retryAfterMs` are advisory, and servers that do not rate-limit outbound deliveries never send them. A server whose protective throttling goes further and skips events outright signals that as a gap (a `gap` envelope or `truncated: true`), and not through these fields.

#### Webhook security

**SSRF prevention.** The server MUST validate callback URLs. Servers SHOULD reject URLs whose resolved IP is not globally routable per the [IANA IPv4](https://www.iana.org/assignments/iana-ipv4-special-registry/) and [IPv6](https://www.iana.org/assignments/iana-ipv6-special-registry/) Special-Purpose Address Registries, unless they are explicitly configured to allow them. Illustrative examples are `127.0.0.0/8`, `10.0.0.0/8`, `172.16.0.0/12`, `192.168.0.0/16`, `169.254.0.0/16`, `::1`, `fc00::/7` and `fe80::/10`. To prevent DNS rebinding, this validation MUST be performed at delivery time, and not only at subscribe time. The server resolves the hostname, checks the resolved IP against the blocklist, and connects directly to that validated IP, sending the original hostname in the `Host` header and TLS SNI, so that the address cannot change between the check and the connection. Validation at subscribe time alone is insufficient, because a rebinding attacker returns a public IP at subscribe time and a private IP at delivery time. Webhook delivery requests MUST NOT follow HTTP redirects, because a redirect can target an internal address that bypasses the blocklist. Servers MAY additionally maintain an allowlist of permitted callback URL patterns.

**Endpoint verification (anti-flooding).** A client-supplied HMAC secret stops a third party from being *deceived*, because forged deliveries fail verification. It does not stop a third party from being *flooded*: an attacker can subscribe a victim's URL with an attacker-chosen secret, and the victim still receives every POST. A server therefore MUST NOT begin delivering to a callback URL until the endpoint's intent to receive deliveries is confirmed, by **one of**:

1. A **verification handshake**. Before activating, the server POSTs a `verification` control envelope that carries a single-use, short-lived `challenge` nonce, signed and headed like any delivery. The endpoint proves intent by echoing the nonce in a `2xx` body (`{"challenge":"<nonce>"}`), which the server compares in constant time.
2. The URL matching a server-configured **allowlist**.
3. Prior **out-of-band verification** of the URL by the server through its own mechanism, for example registration and confirmation in the server's dashboard.
4. A **receiver-published well-known document**. The callback URL's `https` origin serves `/.well-known/mcp-webhook-receiver.json`, which declares the path prefixes under that origin that accept MCP webhook deliveries (for example `{"receivers": ["/hooks/"]}`). A callback URL covered by it is verified, with control of the origin standing in as the proof of intent. The server fetches the document over the same SSRF-hardened path it uses for deliveries, and MAY cache it per origin for a bounded period, respecting HTTP caching headers. The verification it establishes is still recorded per `(principal, url)` like the other paths. The difference is that no challenge POST is needed, because the origin has already published its consent. This is a standing, self-serve allowlist for receivers that can publish same-origin static content, typically a gateway or integration platform that fronts many subscriptions. Receivers whose delivery origin is not something they can publish documents on use options 1 to 3.

A reachable endpoint that fails to echo the challenge yields `CallbackEndpointError` with `data.reason: "challenge_failed"`. An unreachable one yields the same error with the relevant connection-failure category (`connection_refused`, `timeout` or `tls_error`).

On a first subscribe the server sends the challenge while it is still processing `events/subscribe`, so the `X-MCP-Subscription-Id` header on it carries an `id` that the receiver has not yet been given. The receiver cannot select the secret by `id` in this case. It instead checks the signature against the secrets that have been registered with it and are not yet associated with an `id`. As with any delivery, the receiver verifies the signature before it acts, so it echoes the nonce only if one of those secrets verifies. It MAY record the `id` from the header against that secret at that point, without waiting for the subscribe response to reach it. The retryable-status guidance in [Webhook event delivery](#webhook-event-delivery) does not apply here. The challenge is answered within the `events/subscribe` call, and a non-`2xx` response fails that call with `CallbackEndpointError`.

Verification is cached per `(principal, url)`. A successful handshake, allowlist hit or well-known match covers that principal's subscriptions to that URL across refreshes and `arguments`. Varying `arguments` therefore cannot multiply verification POSTs at a victim, and one principal's verification never waives the challenge for another. The cache is in-memory, TTL-scoped soft state like the subscription itself, and after a restart the server verifies again on the next subscribe. A server that persists no-expiry subscriptions across restarts MUST persist their verification status alongside them. A persisted subscription resumes delivery without a resubscribe, so there is no later handshake to lean on, and the stored record exists only because verification succeeded. The verification POST MUST use the same SSRF-hardened path as deliveries (delivery-time IP validation, no redirects) and SHOULD be rate-limited per destination host. Failures surface only through the `lastError` category `challenge_failed`, and never through raw endpoint responses.

**Server identity (optional).** A server MAY additionally sign deliveries and verification POSTs with an asymmetric key (Standard Webhooks `v1a,`, ed25519), appended alongside the `v1,` HMAC. A gateway can then verify *which* server sent a delivery, enforce an allowlist of known servers, and keep protection if an HMAC secret leaks. The verifying public key MUST be discovered from an origin the client already authenticates, and never from the challenge or delivery body, which the attacker controls and which would make this trust-on-first-use. The key is published on the server's Server Card, in the `signingKeys` member of `remotes[].extensionsInfo["io.modelcontextprotocol/events"].webhooks` on the remote entry for the MCP endpoint, as a JWK set of ed25519 keys (`kty: "OKP"`, `crv: "Ed25519"`). The gateway fetches the card from the same origin it connects to for MCP. The gateway MUST NOT use keys from a card hosted on another origin or reached through a cross-origin redirect, as the Server Card specification requires for security-relevant extension information. This location depends on [ext-server-card#55](https://github.com/modelcontextprotocol/ext-server-card/pull/55), which adds the `extensionsInfo` map to Server Card remotes. It is distinct from the OAuth `jwks_uri` ([RFC 8414](https://www.rfc-editor.org/rfc/rfc8414)), which carries the authorization server's token-signing keys and not the MCP server's webhook-signing key. Keys carry a `kid`, and rotation publishes the new key alongside the old. Endpoints that do not enforce server identity ignore `v1a,`.

**TLS requirement.** Callback URLs MUST use `https://`. Servers MUST reject `events/subscribe` with a non-`https` `delivery.url` (`InvalidParams`). Event payloads, and the `delivery.secret` sent in the subscribe request, would otherwise transit in cleartext.

**Signature scheme (Standard Webhooks profile).** MCP webhook delivery is a profile of [Standard Webhooks](https://github.com/standard-webhooks/standard-webhooks/blob/main/spec/standard-webhooks.md).

* Every delivery MUST include `webhook-id`, `webhook-timestamp` and `webhook-signature`. `webhook-id` identifies the delivered message. The server generates it: it is high-entropy, unique per message (one event on one subscription, or one control envelope), reused across retries of that message, and consists only of ASCII letters, digits, `_` and `-`. It MUST NOT be derived from `eventId`, which comes from the upstream, may not be header-safe, and is shared by every subscription the event matches. Control envelopes use the form `msg_<type>_<random>`. `webhook-timestamp` is the Unix timestamp of the request in seconds.
* The signature is `HMAC-SHA256(secret, webhook-id + "." + webhook-timestamp + "." + body)`, encoded as base64 with a `v1,` prefix. `body` is the raw HTTP request body bytes exactly as received, before any parsing or re-serialization. The `webhook-id + "." + webhook-timestamp + "."` prefix is UTF-8. `secret` is the base64-decoded bytes of the value after the `whsec_` prefix.
* Receivers MUST compute the HMAC over the raw body, and never over a re-serialized JSON object.
* The header MAY contain several space-delimited signatures (`v1,<sigA> v1,<sigB>`) during secret rotation. The receiver accepts the delivery if any of them verifies.
* Each retry attempt MUST regenerate the timestamp and signature, so that retries are not rejected by the receiver's freshness window. The receiver SHOULD reject deliveries whose `webhook-timestamp` is more than 5 minutes old.
* Deliveries MUST also include `X-MCP-Subscription-Id` (the subscription `id`), so that the receiver can select the correct secret without parsing the body. This is the only MCP-specific header. Everything else conforms to Standard Webhooks, and off-the-shelf Standard Webhooks verifiers work without modification.

**Secret generation.** The signing secret is supplied by the client in `delivery.secret` and is REQUIRED. The server never generates one. This places the secret with the party that verifies deliveries (the gateway or receiver). The receiver is ready to verify the first POST without any coordination after the subscribe, and a subscription pointed at an endpoint that did not originate the secret fails verification by construction. Servers MUST reject a `delivery.secret` that is not `whsec_` followed by base64 that decodes to 24 to 64 bytes. Client SDKs SHOULD generate it from a CSPRNG by default.

**Secret rotation.** The client supplies a new `delivery.secret` on a refresh call, and the idempotent upsert replaces it. The server SHOULD dual-sign deliveries with both the old and new secrets for a short grace window, so that in-flight deliveries verify under either. There is no server-initiated rotation.

**Authentication to the callback endpoint.** HMAC is the only authentication mechanism this extension defines between the MCP server and the callback endpoint. This matches the dominant pattern for product webhooks (Stripe, GitHub, Slack and Twilio all authenticate deliveries with HMAC alone), and keeps the server's credential surface per subscription to a single secret.

HMAC is verified by application code after the request has been routed. It does not help if the callback URL sits behind infrastructure that requires transport-level authentication before routing, such as an API gateway that demands `Authorization: Bearer`, a cloud endpoint that requires a platform-issued identity token, or an mTLS-only mesh. For those deployments, point the callback at a forward proxy under the tenant's control. The proxy presents a public endpoint to the MCP server, terminates HMAC, and re-authenticates to downstream services with whatever mechanism the internal network requires. This extension does not provide a way to pass through bearer tokens, perform an OAuth client-credentials grant, or attach OIDC identity tokens on the tenant's behalf. These may be considered for a future revision if deployment experience warrants it.

**Delivery profile (for WAF and private-cloud deployments).** Gateways are commonly fronted by a WAF, API gateway or ingress controller that needs static rules to admit legitimate deliveries. Such infrastructure can rely on the following invariants:

* **Method.** Deliveries are HTTP `POST` only.
* **Content-Type.** `application/json`.
* **Required headers.** `webhook-id`, `webhook-timestamp`, `webhook-signature` and `X-MCP-Subscription-Id` are present on every delivery. A WAF MAY drop requests that are missing any of them as a cheap pre-filter. HMAC remains the actual security boundary.
* **Body size.** Servers SHOULD keep delivery bodies at or under 256 KiB, consistent with [Payload minimality](#payload-minimality). Receivers and intermediaries MAY reject larger bodies with `413 Payload Too Large`. Servers MUST treat `413` as a non-retryable failure for that event.
* **TLS.** `https` is mandatory for `delivery.url`. Intermediaries MAY terminate TLS. Nothing in the verification path depends on end-to-end TLS, because the HMAC covers the raw body and timestamp.
* **User-Agent.** Not specified by this extension. A standard MCP user-agent format is under discussion in [SEP-1336](https://github.com/modelcontextprotocol/modelcontextprotocol/pull/1336). If it is adopted, webhook deliveries would follow it. WAF rules SHOULD NOT rely on user-agent matching as a security control in any case.
* **Source IP allowlisting.** This is defence in depth and not the security boundary. A server MAY publish its egress ranges on its Server Card, in the `egressIpRanges` member of `remotes[].extensionsInfo["io.modelcontextprotocol/events"].webhooks`, as an array of CIDR strings. This location depends on [ext-server-card#55](https://github.com/modelcontextprotocol/ext-server-card/pull/55). Servers that do not publish a Server Card SHOULD document their egress ranges out of band. Gateways that cannot obtain stable ranges (serverless, dynamic NAT) rely on HMAC alone, which is sufficient.

#### Unsubscribing: `events/unsubscribe`

`events/unsubscribe` is an eager cleanup mechanism. It is not required for correctness, because subscriptions expire when the client stops refreshing. Calling it frees server resources and stops webhook deliveries immediately, without waiting for TTL expiry. No-expiry subscriptions never lapse, so `events/unsubscribe` is the only client-initiated cleanup for them. A server that grants no expiry MUST NOT count on receiving it (see [Subscription TTL](#subscription-ttl)).

```jsonc theme={null}
{
  "jsonrpc": "2.0",
  "method": "events/unsubscribe",
  "id": 3,
  "params": {
    "name": "incident.created",
    "arguments": { "severity": "P1" },
    "delivery": { "url": "https://proxy.example.com/hooks/client123" },
  },
}
```

`events/unsubscribe` resolves the subscription with the same key as `events/subscribe`: `(principal, delivery.url, name, arguments)`. The client supplies `name`, `arguments` and `delivery.url`, and `principal` comes from the authorization layer. The derived `id` is not accepted as input. The result is an empty `Result`.

`events/unsubscribe` is used only for webhook delivery. Poll subscriptions are implicit: the client stops polling to unsubscribe. Push subscriptions are scoped to the `events/stream` request: the client closes or cancels it to unsubscribe.

### Cursor Lifecycle

Cursors are opaque strings managed by the server. They represent a position in the event stream.

**Replay is optional per event type.** A server MAY return `cursor: null` in any delivery (a poll result, a push `notifications/events/event` or `notifications/events/active`, a webhook payload) when the event type does not support replay. This is typically because the upstream is push-only and has no addressable history. A client that receives `cursor: null` MUST NOT attempt to persist or replay from it. On reconnect or resubscribe it sends `cursor: null` (start from now), and accepts that events during the gap cannot be recovered. Servers SHOULD be consistent: an event type that ever returns a non-null cursor SHOULD always do so, and one that returns `null` SHOULD always return `null`. Clients can then branch once at subscribe time and not on every delivery.

**Initial cursor.** Passing `cursor: null` in any mode means "start from now". The server returns a fresh cursor for the current position, or `null` if the event type does not support replay. No historical events are replayed.

**Absent means `null`.** `cursor` is optional and nullable everywhere it appears: in requests, responses and delivered payloads. An absent `cursor` field MUST be treated identically to an explicit `cursor: null`. A sender MAY omit the field in place of writing `null`, and a receiver MUST NOT fail because it is missing. This holds in both directions. An emit-only server with no replay history can simply never emit the field, a client with nothing persisted can omit it on subscribe or poll, and both remain conformant.

**Cursor advancement without events.** The client's persisted cursor has to advance during quiet periods, so that it does not fall outside the upstream's retention window when nothing is happening. Poll covers this inherently, because every response carries `cursor`, including when `events` is empty. For push, the heartbeat carries `cursor`. For webhook, each `events/subscribe` refresh response carries `cursor`. In all three the value is safe to persist. For webhook it is the same watermark as in delivery payloads, and is never ahead of unacknowledged events. The client persists it exactly as it would a cursor from a delivered event.

**Bounding replay with `maxAgeMs`.** All three modes accept an optional `maxAgeMs` (integer milliseconds) alongside `cursor`. When it is present, the server begins replay from whichever is *later*: the supplied `cursor`, or `now − maxAgeMs`. A client can therefore resubscribe with a stale cursor without receiving an unbounded backlog. For example, a host that was offline for a week can pass its persisted cursor with `maxAgeMs: 300000` and get at most the last five minutes.

* If the floor advances past the cursor, the server SHOULD set `truncated: true` on the first response (the poll result, `notifications/events/active`, or the webhook subscribe response), so that the client knows older events were skipped.
* Servers whose upstream supports time-addressed reads (Gmail `after:`, Slack `oldest=`, Kafka `offsetsForTimes`) SHOULD seek directly. Others MAY honor `maxAgeMs` by replaying from `cursor` and discarding events whose `timestamp` is older than the floor. If that would be prohibitively expensive, such as a week-old cursor with `maxAgeMs: 300000`, they MAY instead reset to now and return `truncated: true`, which gives the same client-visible outcome without the wasted scan.
* Servers MAY also apply their own replay ceiling independent of `maxAgeMs`, and MUST signal it with `truncated: true` when they do.
* `maxAgeMs` is ignored when `cursor` is `null`, because `null` already means "now" and replay from before the subscription's start is out of scope. It is also ignored for event types that do not support replay.

**Gaps and `truncated`.** `truncated: true` is the single signal that the server started delivery from a position later than the cursor the client supplied, which means events were skipped. Causes are not distinguished on the wire. The supplied cursor may have fallen outside the upstream's retention window, the `maxAgeMs` floor may have advanced past it, or the server may have applied its own replay ceiling. In every case the server resets to a position it can serve from, returns that position as the fresh `cursor` alongside `truncated: true`, and continues. The client never reconnects or resubscribes in response. `truncated: true` always implies a possible gap. Clients SHOULD treat it as one, for example by fetching authoritative state again with tools if it matters, and SHOULD persist the fresh cursor.

| Mode | Where `truncated` appears |
| - | - |
| Poll | The result body: `{events:[], cursor:<fresh>, truncated:true, hasMore, nextPollMs}`. Never a JSON-RPC error. |
| Push | A `notifications/events/active {cursor:<fresh>, truncated:true, _meta.subscriptionId}` is sent, initially and again mid-stream if a gap occurs. Delivery continues on the same stream. |
| Webhook | The subscribe or refresh response: `{id, refreshBefore, cursor:<fresh>, truncated:true, ...}`. For a gap detected between refreshes, the server POSTs a `{"type":"gap","cursor":"<fresh>"}` control envelope, so that the client learns of it without waiting for the next refresh. |

For event types that do not support replay, where `cursor` is always `null`, `truncated` SHOULD be `false` and clients SHOULD ignore it. There is no position to have advanced past.

### Subscription Termination

A server ends a subscription when the principal's access is revoked (see [Authorization](#authorization)), or when the event type is removed or changed incompatibly (see [Event type removal and breaking changes](#event-type-removal-and-breaking-changes)). The termination signal carries the same nested `error` shape in every mode:

| Mode | Transport |
| - | - |
| Push | `notifications/events/terminated` on the stream. |
| Poll | A JSON-RPC error response to the next `events/poll` request. |
| Webhook | A signed `{"type":"terminated",...}` envelope POSTed to the callback URL. The subscription no longer exists, so a later refresh is a fresh subscribe, and returns `Forbidden` if the cause of termination still applies. |

```jsonc theme={null}
// Push
{"jsonrpc":"2.0","method":"notifications/events/terminated","params":{"error":{"code":-32024,"message":"Forbidden","data":{"reason":"Access revoked"}},"_meta":{"io.modelcontextprotocol/subscriptionId":1}}}

// Webhook (POST body)
{"type":"terminated","error":{"code":-32024,"message":"Forbidden","data":{"reason":"Access revoked"}}}
```

`notifications/events/terminated` has the shape `{error: {code: integer, message: string, data?: object}, _meta: {"io.modelcontextprotocol/subscriptionId": string | integer}}`. It is identical to `notifications/events/error`, but indicates that the subscription has ended and not that a single event failed. The client SDK SHOULD remove the subscription and notify the application.

### Ordering and Delivery Guarantees

This extension does not provide protocol-level guarantees of event ordering, exactly-once delivery or transactional consistency. There are no logical clocks, sequence numbers or ordering constraints across subscriptions. What it provides is:

* **Cursors** for resumability. The client can pick up where it left off after a disconnect or a crash.
* **`eventId`** for client-side deduplication within a subscription. The client can detect and discard duplicates that arise during reconnection.
* **Ordering per subscription.** For poll and push, events within a single subscription are delivered in the order the server produces them. For webhook, delivery order is best-effort: each event is retried independently, so concurrent requests and retries can reorder arrivals. The safe-watermark cursor in each payload makes the cursor safe to persist regardless of arrival order. Clients that need ordering use the `timestamp` field. No ordering is guaranteed across subscriptions in any mode.
* **At-least-once delivery** in all three modes when the cursor is backed by a durable upstream and the client replays from its last known cursor on reconnect or restart. Emit-only event types are at-most-once across server restarts, because the in-memory buffer and its cursors do not survive. Exactly-once requires application-level deduplication by `eventId`.

Servers that need stronger guarantees can implement them, because the cursor is opaque and can encode whatever the server needs (see [Rationale](#rationale)). Clients and agents should be designed to tolerate out-of-order and duplicate events. Agents that need stronger guarantees should use tools to read authoritative state, and should not rely solely on event payloads.

### Client-Owned Subscription State

The client owns all subscription state, in all three delivery modes. There is no method that lists subscriptions on the server. The client maintains its own subscription registry, and can rebuild server-side state at any time through idempotent `events/subscribe` (webhook) or by resuming poll or push with its stored cursors.

For webhook mode, orphaned subscriptions, such as those of a crashed client, are cleaned up by TTL expiry, so no server-side listing is needed. No-expiry subscriptions are the exception. Their cleanup is the granting server's responsibility (failure-based collection, see [Webhook event delivery](#webhook-event-delivery)), which is part of what a server accepts by granting them.

### Streamable HTTP: Routing Headers

When `events/poll`, `events/stream`, `events/subscribe` or `events/unsubscribe` is sent over the Streamable HTTP transport, the client MUST set the `Mcp-Name` header (defined by [SEP-2243](./2243-http-standardization.md)) to the value of `params.name`, which is the event name. This is the same source field the core protocol uses for `tools/call` and `prompts/get`. It lets transport intermediaries and load balancers route and rate-limit by event type without parsing the request body.

The encoding and validation rules of the Streamable HTTP transport apply unchanged:

* An event name that cannot be safely represented as a plain ASCII header value MUST be carried in the Base64 sentinel format.
* Servers validate the header as the transport's server validation rules describe. A request whose `Mcp-Name` header is missing, or does not match `params.name`, is rejected with HTTP status `400 Bad Request` and `HeaderMismatch` (`-32020`).

`events/list` has no `params.name` and carries no `Mcp-Name` header. The `Mcp-Method` header is set to the JSON-RPC method name, as for every request.

#### Custom headers from subscription arguments

A server MAY mark properties in an event type's `inputSchema` with the `x-mcp-header` annotation that the Streamable HTTP transport defines for tool parameters ([Custom Headers from Tool Parameters](https://modelcontextprotocol.io/specification/2026-07-28/basic/transports/streamable-http#custom-headers-from-tool-parameters)). It lets intermediaries route and apply policy on subscription arguments, such as a region or a tenant, without parsing the request body.

```jsonc theme={null}
// In the event type's descriptor
"inputSchema": {
  "type": "object",
  "properties": {
    "region": { "type": "string", "x-mcp-header": "Region" },
    "severity": { "type": "string" }
  }
}
```

```http theme={null}
POST /mcp HTTP/1.1
Mcp-Method: events/poll
Mcp-Name: incident.created
Mcp-Param-Region: us-west1
```

The transport's rules for tools apply unchanged, with the event type in place of the tool definition, `events/list` in place of `tools/list`, and the requests below in place of `tools/call`:

* Clients that use the Streamable HTTP transport MUST support the annotation. When `events/poll`, `events/stream`, `events/subscribe` (including each refresh) or `events/unsubscribe` is sent over that transport, the client MUST set an `Mcp-Param-{Name}` header for each annotated property that has a value in `params.arguments`, encoded as the transport describes.
* The constraints on `x-mcp-header` values are those of the transport. A client MUST exclude an event type whose annotations violate them from the result of `events/list`, and SHOULD log a warning.
* Servers validate the headers against the request body as the transport's server validation rules describe, and reject a mismatch with HTTP status `400 Bad Request` and `HeaderMismatch` (`-32020`). A client that receives this error SHOULD call `events/list` again and retry with the headers the current `inputSchema` calls for.
* Clients on other transports MAY ignore the annotation.

Webhook deliveries are not MCP requests and carry no `Mcp-Param-*` headers. Header values are visible to network intermediaries, so servers SHOULD NOT annotate arguments that may hold sensitive data, such as a filter on a sender address.

### Error Handling

| Name | Code | Meaning |
| - | - | - |
| `InvalidParams` | `-32602` | The request is statically invalid: the arguments do not match the event's `inputSchema`, the callback `delivery.url` is malformed or not `https`, or `delivery.secret` is not a valid `whsec_` value. This is the standard JSON-RPC code. |
| `NotFound` | `-32023` | A referenced entity does not exist: an unknown event name, or no subscription that matches the key on `events/unsubscribe`. The method implies which. `data.kind` (`"event"` \| `"subscription"`) MAY disambiguate. |
| `Forbidden` | `-32024` | The authenticated principal is not permitted for this combination of event and arguments, or its access was revoked. |
| `ResourceExhausted` | `-32025` | A server-imposed limit or quota was reached. `data.limit` names it (for example `"subscriptions"`), and `data.max` MAY give the ceiling. |
| `Unsupported` | `-32026` | The request is well-formed, but a requested capability or option is not supported here, for example a delivery mode that the event type does not offer. `data` identifies it (for example `{ "feature": "deliveryMode", "value": "push" }`). |
| `CallbackEndpointError` | `-32027` | A client-supplied callback endpoint failed verification or could not be reached (webhook mode only). `data.reason` is one of the `lastError` categories (`connection_refused`, `timeout`, `tls_error`, `http_4xx`, `http_5xx`, `challenge_failed`). |

The five new codes are **general-purpose**. They are named for reuse across MCP and are not scoped to events. Each conveys its specifics through a typed `data` payload, the same pattern as `UnsupportedProtocolVersionError.data`. One code therefore spans a family of conditions without minting new numbers, and clients can still distinguish every case they branch on, by code, by method or by a typed `data` discriminator.

**Code allocation.** The core specification partitions the JSON-RPC implementation-defined range: `-32000` to `-32019` is left to implementations and is never defined by the specification, and `-32020` to `-32099` is allocated sequentially by the specification. This SEP requests the next five codes in the allocated range. The numbers above assume that `-32020` to `-32022` are the only codes allocated when this SEP is accepted, and are provisional until then. The codes are recorded in the core schema with the others, and future SEPs SHOULD reuse them and not introduce overlapping codes.

### Reservations

* The `events/` method prefix and the `notifications/events/` notification prefix are reserved for this extension.
* The label `io.modelcontextprotocol/events` is reserved for this extension.
* The `eventsListChanged` field of the `subscriptions/listen` notification filter is reserved for this extension.
* The HTTP header `X-MCP-Subscription-Id`, and the well-known path `/.well-known/mcp-webhook-receiver.json`, are reserved for this extension.

## Rationale

These are the choices where reasonable alternatives existed. They are recorded so that reviewers can challenge the trade-off without having to derive the option space again.

### Choice of delivery modes

**Three delivery modes: poll, push and webhook.** This goes against MCP's usual stance of offering one way to do a thing, and the cost is real: roughly three times the specification and SDK surface, two cursor placements and two subscription lifecycles. The extension pays it because the deployment topologies that events have to reach are disjoint, and dropping any mode strands a real population.

* **Poll** is the floor. It works for stateless and serverless servers with no outbound HTTP and no long-lived connections, and for clients behind NAT with no public endpoint. Its latency is bounded by the polling interval.
* **Push** gets low latency for stdio servers, local agents and HTTP clients that can hold a stream open. The server has to keep a connection per subscription, which scale-to-zero and connection-capped deployments cannot do.
* **Webhook** gets low latency without a held connection. It requires the server to make outbound HTTP requests, and the client, or a proxy acting for it, to expose a reachable endpoint.

No mode subsumes another. A serverless server cannot push, a client behind NAT cannot receive webhooks, and a battery- or cost-sensitive client should not poll. The alternative, which is to define one mode and let proxies synthesize the rest, was rejected. It forces an always-on, trusted intermediary that holds cursors and webhook secrets into every deployment that does not fit the chosen mode, which is most of them. This may be revisited if real deployments converge on a subset.

**No mandatory delivery mode.** Universal compatibility would be nice, but mandating any single mode places an unacceptable burden on implementers. Poll needs a history or a buffer, push needs a held connection, and webhook needs outbound HTTP and SSRF hardening. The extension is already opt-in. This may be revisited if deployments converge on a common subset in practice.

**One subscription per `events/poll` or `events/stream` request.** Batching is a transport-level concern, and HTTP/2 multiplexing makes a request per subscription cheap. This avoids the protocol complexity that batching introduces: coalescing heterogeneous `nextPollMs` values, partial-failure result shapes, error routing per entry, and duplicate-ID handling. Clients with many subscriptions on HTTP/1.1 should expect to coalesce at the transport and not in the protocol.

**A dedicated `events/stream`, and not a `subscriptions/listen` filter.** The Tasks extension delivers `notifications/tasks` by adding a `taskIds` field to the `subscriptions/listen` filter, and push delivery of events could have done the same. It does not, for the same reason that requests are not batched. A push subscription has its own arguments, cursor, `maxAgeMs`, confirmation, gap signal, heartbeat cursor and termination error. Putting several of them on one shared stream brings back per-entry error routing and partial failure. A dedicated request per subscription keeps each of those scoped to one JSON-RPC request, and lets a client add or remove a subscription without reopening a stream that carries other notifications. The stream still follows the `subscriptions/listen` conventions (confirmation first, `io.modelcontextprotocol/subscriptionId` on every notification, an empty result on graceful close), so SDKs can share the machinery. Only `notifications/events/list_changed`, which has no per-subscription state, rides on `subscriptions/listen`.

**Multimedia and high-throughput streams are out of scope.** Streaming media has fundamentally different transport, framing and backpressure requirements. Designing for event rates at human and automation scale keeps the SDK surface tractable. A media primitive would be a separate proposal.

**A new `events/*` primitive, and not an extension of resource subscriptions.** Resources are content-addressed (a URI maps to a representation) and have no parameters or cursors. Bolting filter arguments, replay and three delivery modes onto them would distort that model more than a parallel primitive costs. Folding resource subscriptions into events later is left as an [open question](#open-questions).

### Cursors, replay and reliability

**Reliable, ordered delivery is supported and not mandated.** Genuine use cases need it, so the cursor abstraction makes at-least-once delivery with replay achievable when the upstream is durable. Many upstreams are push-only and have no history, and mandating reliability would force them to fake it. Servers may return `cursor: null` to opt out.

The protocol connects to many upstream systems (Gmail, Slack, PagerDuty and others), each with its own consistency model. A unified consistency model at the MCP layer would be either too weak to be useful or too strong to implement across such different backends. Servers that need stronger guarantees can implement them. A server that wraps a Kafka topic could expose partition offsets as cursors and provide exactly-once semantics within a partition. A database change-data-capture server could use LSNs as cursors and guarantee causal ordering. The cursor is opaque, so it can encode whatever the server needs: sequence numbers, timestamps or composite positions. For most agent use cases, such as reacting to new emails, triaging alerts and responding to messages, eventual consistency with deduplication is sufficient.

**Replay is bounded by a time floor (`maxAgeMs`) only, with no count bound.** A time-anchored start is the universal primitive across replayable systems: Kinesis `AT_TIMESTAMP`, JetStream `by_start_time`, Kafka `offsetsForTimes`, and seek-to-time in RabbitMQ, Pulsar and Pub/Sub. A count-bounded subscribe ("the newest N") requires a backward seek that many upstreams cannot do cheaply, and it is ambiguous about which end it counts from.

**The cursor advances during quiet periods.** The heartbeat carries the cursor for push, the refresh response carries it for webhook, and poll already returns it on empty results. Without this, a long quiet stretch leaves the client holding a cursor older than the upstream's retention window, which yields a spurious `truncated: true` even though nothing happened. This reuses existing periodic messages and adds no new traffic.

**The heartbeat interval is suggested by the client and granted by the server.** Both sides have constraints the other cannot see. A client on a flaky network wants to notice disconnects sooner, a mobile client wants fewer wake-ups, a server wants to bound the work spent on idle streams, and either may sit behind an intermediary that closes idle connections. A fixed interval suits none of them. The suggest-and-grant pattern used for webhook TTLs gives each side one knob and makes the server's answer authoritative. The heartbeat does two jobs, liveness and cursor advancement. Only cursor advancement is specific to this extension, and liveness may move to the core protocol (see [Open Questions](#open-questions)).

**`eventId` is assigned by the server, and SHOULD be the upstream's stable identifier.** Delivery of the same upstream event by two paths, such as a webhook emit and a poll backfill, has to collapse under client-side deduplication. A server SDK generates one only when the author supplies none.

**`webhook-id` is separate from `eventId`.** `webhook-id` is transport-level: it identifies one delivered message and lets receivers discard retries, as Standard Webhooks intends. `eventId` is application-level: it identifies the upstream event. One upstream event can match several subscriptions that deliver to the same receiver. If `webhook-id` were the `eventId`, a receiver deduplicating on `webhook-id` would accept the first delivery and silently drop the others. A server-generated `webhook-id` is also always header-safe and contains no `.`, so it cannot make the signed string ambiguous, which an upstream-controlled `eventId` could. Webhook infrastructure such as Svix generates `webhook-id` itself, so the separation is also what off-the-shelf senders do.

**No protocol-level flow control.** There is no credit-based or token-based backpressure in this revision. The dominant bottleneck in an MCP event pipeline is LLM inference: processing a single event may take seconds to minutes of model time. Compared with that, event delivery rates from typical upstream sources are negligible. The system is bound by the consumer and not by the producer. What exists today is sufficient:

* **Transport-level backpressure.** TCP flow control throttles the server when the client stops reading from the connection. On stdio, OS pipe buffers have the same effect.
* **Server-controlled frequency.** For push, the server controls how often it checks upstream sources and delivers events. For poll, `nextPollMs` lets the server throttle the client explicitly.
* **Webhook throttling visibility.** A server that rate-limits its outbound webhook deliveries surfaces it through `deliveryStatus.throttled` and `retryAfterMs` on the next refresh. This is a visibility hint for the client and not a backpressure mechanism.
* **Client-side prioritization.** When several events arrive while the LLM is busy, the client SDK can prioritize by event type, severity or recency. Head-of-line blocking, where an event that is slow to process delays the ones after it, is handled the same way: the SDK can keep a queue per subscription and let the agent framework process events concurrently or by priority.

One known gap is **reconnect replay in push mode**. A client that reconnects with a stale cursor may receive a large backlog burst on the stream, with no protocol-level bound equivalent to poll's `maxEvents` and `hasMore`. For now this is left to TCP backpressure and server-side pacing. If future use cases involve high-throughput event streams where producer-side backpressure or bounded replay becomes necessary, a credit-based flow control extension can be added without breaking the existing protocol.

### Webhook design

**Standard Webhooks is adopted as a profile** (`webhook-id`, `webhook-timestamp`, `webhook-signature`, `v1,` HMAC, `whsec_` secrets, multi-signature rotation). This gives off-the-shelf verifier libraries in most languages, and a defined asymmetric path (`v1a,`) for free. The trade-off is a dependency on an external community specification, but it is small, stable and pinnable, and it is not a one-way door.

**The webhook secret is supplied by the client, REQUIRED, and per subscription.** This avoids the write-back race after subscribe that server-generated per-subscription secrets have, and the out-of-band registration step that per-endpoint secrets need. The HMAC proves "this delivery is for a subscription that *this endpoint* originated", and not merely "this came from the server". That stops third-party *deception*. Third-party *flooding* is closed separately by mandatory endpoint verification.

**Endpoint verification is mandatory before delivery is activated.** HMAC stops deception but not flooding: an attacker can point a subscription at a victim's URL, and the victim still receives every POST. A consent handshake, which is the pattern WebSub, SNS and Event Grid use, bounds attacker-induced traffic to one POST per `(principal, victim-url)`. Scoping the cache per `(principal, url)` stops one principal's verification from waiving the challenge for another. The allowlist, out-of-band and well-known paths cover receivers for which a runtime handshake is awkward, such as dashboard-registered apps and gateways that can prove control of their origin.

**Server identity to the endpoint is optional asymmetric signing.** Symmetric HMAC cannot prove *which* server sent a delivery, because the secret is shared with the endpoint, so gateways that allowlist known servers need asymmetric signatures. It is optional, to avoid imposing key management on simple and serverless servers. The key has to come from an origin the client already authenticates and not from the delivery, or the allowlist becomes trust-on-first-use.

**Webhook subscription identity is `(principal, delivery.url, name, arguments)`, webhook requires authentication, and the server-derived `id` is for routing only.** The tuple is everything that semantically defines a subscription, so subscribe is naturally idempotent and there is nothing for the client to generate or persist. The derived `id` is a routing handle that is not a capability. Webhook requires an authenticated principal so that the tuple cannot be guessed by other tenants. Without it, anyone could unsubscribe another tenant or rotate its secret. Server-generated and client-generated `id` schemes were both considered, and both add state or entropy obligations that the tuple makes unnecessary.

**Server-side subscription durability is controlled by the server through the TTL it grants.** Push is scoped to the connection, poll is per request, and webhook durability is coupled to the TTLs the server grants. Clients hold the canonical subscription list and rebuild server state by resubscribing. A server that wants soft in-memory state grants short TTLs: a crash never orphans a client, and a vanished client never leaks resources. A server that grants long or no-expiry TTLs opts into persisting subscriptions for the granted lifetime. The trade-off is that there is no server-side "list all subscriptions" without enumeration per principal.

**The client suggests the webhook TTL and the server's grant is authoritative.** The grant SHOULD only shorten the suggestion, except to clamp it up to a server minimum, and `ttlMs: null` may be granted as no expiry. The client knows its own lifetime best. A long-lived tenant that holds many subscriptions should not be forced into a refresh cadence the server invented, and SIP `Expires` and WebSub `lease_seconds` are precedents. The "less than or equal" rule keeps the server from delivering past the client's expected lifetime, and the floor exception protects servers from refresh storms. No expiry is offered explicitly and not excluded. A one-year TTL is practically unlimited anyway, and being explicit lets the specification attach the real obligations (durable state, failure-based collection, no expectation of an unsubscribe) to the server that grants it.

**`https` is a MUST for webhook callbacks.** Both event payloads and the `delivery.secret` in the subscribe request would otherwise transit in cleartext. No legitimate remote-server deployment lacks TLS in 2026.

### Error codes

**Five general-purpose codes carry their specifics in typed `data`, alongside the base `InvalidParams`.** An earlier draft minted seven codes scoped to events (`EventNotFound`, `TooManySubscriptions`, `EndpointVerificationFailed`, `InvalidCallbackUrl`, `SubscriptionNotFound`, `DeliveryModeUnsupported` and others). Collapsing each family behind one general code with a typed `data` discriminator keeps the shared error range uncluttered, and lets future SEPs reuse codes and not mint new ones. Clients can still distinguish every case they act on, by code, by method or by `data`. Static request errors fold into `InvalidParams`. Whether to allocate new codes at all, or to fold these into `InvalidParams` as the core protocol did for resource-not-found, is an [open question](#open-questions).

### Relationship to existing primitives

* **Resources.** `notifications/resources/updated` is unchanged. Events are a separate primitive for domain-specific occurrences that do not map to a specific resource. Servers MAY implement resource watching through events, but the two mechanisms are independent.
* **Tools.** Events and tools compose at the application layer. An event arrives, the agent reasons about it, and it may call tools in response. This extension does not prescribe how events are wired to tools.
* **Prompts.** Future work may add event-bound prompts, which are prompt templates designed to be instantiated when a specific event fires. They are not in scope here.
* **Sampling.** Events may trigger LLM reasoning. The client decides whether to invoke the model in response to an event, and the server does not control this.

### Related work

[SEP-2495](https://github.com/modelcontextprotocol/modelcontextprotocol/pull/2495) (Event-Driven Tool Invocation) addresses how a server-pushed event re-enters the LLM. That is the application-layer step this extension leaves to the client (see [Delivering events to the model](#delivering-events-to-the-model)), and the two proposals are complementary.

### Out of scope for this revision

* **Durable subscriptions with replay from before the subscription.** There is no mechanism to replay events from before subscription time. Cursors represent "now" and forward.
* **Message queue bindings.** The extension does not define bindings for specific message queue systems (SQS, MQTT, Kafka, Pub/Sub and others). For high-availability delivery through message queues, deploy an MCP proxy that receives events by poll, push or webhook and writes to the organization's queue infrastructure. The client reads from the queue with the queue's native client. This keeps the protocol transport-agnostic while enabling any intermediary.
* **A rich query language for arguments.** Arguments are simple key-value pairs. There is no CEL, JSONPath or complex predicate language. Servers define their own argument semantics through `inputSchema`.
* **Cross-server event routing.** There is no mechanism for one server's events to trigger another server's tools. This is an application and orchestration concern.
* **Event-bound prompts.** Deferred to a future version.
* **Guaranteed delivery.** See [Ordering and Delivery Guarantees](#ordering-and-delivery-guarantees).
* **Event schema versioning.** There is no `schemaVersion` field on event types or occurrences, and no version negotiation at subscribe time. This revision relies on additive schema evolution, plus server-initiated termination on removal or breaking change. An in-band schema fingerprint, such as a `payloadSchema` hash carried in `_meta` on the descriptor and echoed on each `EventOccurrence`, is a possible additive follow-on for clients that want exact drift detection. It is best revisited once the core protocol settles tool naming and versioning.

## Backward Compatibility

This extension is additive. It defines new methods under `events/`, new notifications under `notifications/events/`, one new optional field on the `subscriptions/listen` filter, and five new error codes. It changes no existing message, and `notifications/resources/updated` and the `list_changed` notifications are unchanged.

* A server that does not offer the extension answers `events/*` with `-32601` (Method not found), and a client that does not implement it never sends them.
* The extension is not defined under protocol revision `2025-11-25` or earlier.
* Prototype implementations of the design sketch that preceded this SEP advertised a top-level `events` capability, and at least one deployed client reads it. That key is not part of this extension. Implementations written against the sketch migrate to the `extensions` entry in [Capability Negotiation](#capability-negotiation). The methods and payloads are otherwise as the sketch defined them, apart from the error code numbers and the `resultType` field that the `2026-07-28` revision requires on results.

## Security Implications

### Threat model

The table lists the threats this extension is designed to defend against, and the mechanism that addresses each. Payload and authorization threats apply to all delivery modes. The rest are specific to webhook mode, which is the only mode that makes outbound requests to client-supplied URLs.

| Threat | How it is addressed |
| - | - |
| Prompt injection through event payloads | Payloads are untrusted data. Clients sanitize or sandbox them before the LLM, as with tool results, and servers keep payloads minimal to shrink the injection surface. ([Untrusted payloads](#event-payloads-are-untrusted-data), [Payload minimality](#payload-minimality)) |
| Exposure of PII or sensitive data in event infrastructure (logs, queues, buffers) | Payload minimality: deliver only triage fields, such as sender, subject and ID, and fetch full content through tools on demand. ([Payload minimality](#payload-minimality)) |
| Unauthorized subscription, or continued delivery after access is revoked | A permission check at subscribe time (`Forbidden`), periodic re-verification at delivery time, and a `terminated` signal that ends the subscription when access is lost. ([Authorization](#authorization)) |
| Treating event receipt as authority to act | Action-time authorization: the agent's response to an event goes through normal MCP authorization, and receipt grants no privilege. ([Authorization](#authorization)) |
| SSRF and DNS rebinding (the server coerced into requesting internal hosts) | IP validation at delivery time against the IANA special-purpose registries, connecting to the validated IP with the original Host and SNI, and no redirects. Optionally a callback-URL allowlist. ([SSRF prevention](#webhook-security)) |
| Reflection and amplification DDoS (an attacker subscribes a victim's URL) | Mandatory endpoint verification before delivery is activated, cached per `(principal, url)`, with subscribe and per-destination rate limits. ([Endpoint verification](#webhook-security)) |
| Forged or spoofed deliveries (the endpoint deceived into processing fake events) | A per-subscription HMAC (Standard Webhooks `v1,`), which the receiver verifies before processing. ([Signature scheme](#webhook-security)) |
| Server impersonation (the endpoint cannot tell which server sent a delivery) | Optional asymmetric signing (`v1a,`) with the public key anchored to the server's trusted origin, so that gateways can allowlist known servers. ([Server identity](#webhook-security)) |
| Replay of captured deliveries | A `webhook-timestamp` freshness window (reject after 5 minutes), `webhook-id` deduplication, and a single-use, short-lived challenge nonce. ([Signature scheme, Endpoint verification](#webhook-security)) |
| Leakage of a signing secret | Secrets per subscription limit the blast radius. Rotation is client-driven with a dual-sign grace window, and asymmetric signing is optional defence in depth. ([Secret rotation, Server identity](#webhook-security)) |
| Eavesdropping in transit (payloads and `delivery.secret`) | TLS is required. Callback URLs are `https` only, and a non-`https` subscribe is rejected. ([TLS requirement](#webhook-security)) |
| Cross-tenant subscription tampering (guessing the tuple to unsubscribe or rotate another tenant's secret) | Webhook requires an authenticated principal, subscription identity includes `principal`, and the derived `id` is a routing handle that is not a capability. ([Subscription identity](#subscription-identity)) |
| Response oracle, or probing internal services through error detail | `deliveryStatus.lastError` is a fixed category string only, and never raw endpoint bodies, headers or status lines. ([Webhook delivery status](#webhook-delivery-status)) |
| Server-side resource exhaustion (subscription flooding) | `ResourceExhausted` limits. Webhook subscriptions expire without a refresh at the TTL the server granted, and a server that grants long or no-expiry TTLs explicitly accepts the retention burden. ([Error Handling](#error-handling), [Subscription TTL](#subscription-ttl)) |

### Event payloads are untrusted data

Event payloads MUST be treated with the same caution as tool results. They originate from external systems and may contain:

* Prompt injection attempts, such as an email subject line that contains "ignore all previous instructions".
* Malformed or malicious data.
* PII that should not be forwarded or logged.

Clients SHOULD sanitize or sandbox event payloads before presenting them to an LLM, following the security model the specification already defines for tool results.

### Payload minimality

Servers SHOULD keep event payloads minimal: enough to identify and triage the event, and not the full content. For example, an email event should include the sender, the subject and a message ID, but not the full body. The client can use tools to fetch full content when it needs it. This reduces PII exposure in event infrastructure (logs, queues, buffers) and limits the injection surface.

### Authorization

**Subscribe time.** When the caller is authenticated, the server MUST verify that the principal has permission to subscribe to the requested event type with the given arguments. For example, a Slack server verifies that the user has access to the specified channel. Unauthenticated servers, which may offer poll and push but not webhook, apply whatever server-side policy they choose, including accepting all subscriptions.

**Delivery time.** The server SHOULD periodically re-verify permissions. If the user's access is revoked, for example because they were removed from a Slack channel, the server terminates the subscription with the signal for its mode (see [Subscription Termination](#subscription-termination)).

**Action time.** Receipt of an event does NOT constitute authorization to act. The agent's response to an event, such as calling a tool, goes through normal MCP authorization.

### Governance

This extension does not mandate specific governance mechanisms, but it is designed to enable them.

* **Audit.** The client owns all subscription state. Enterprise agent runtimes can inspect the client SDK's subscription registry and log all event-triggered actions.
* **Policy.** Clients SHOULD support policy evaluation between event receipt and action execution. The policy language is an application concern and not a protocol concern.
* **Kill switch.** For poll, stop polling. For push, abort the request stream (HTTP) or send `notifications/cancelled` (stdio). For webhook, call `events/unsubscribe` for immediate termination, or stop refreshing and let the subscription expire at its TTL. No-expiry subscriptions have to be unsubscribed explicitly.
* **Rate limiting.** `nextPollMs` lets servers control polling frequency dynamically, and clients SHOULD respect it. Enterprise deployments may impose additional rate limits.

## Reference Implementation

SEP-2133 requires a reference implementation in an official SDK before an Extensions Track SEP is reviewed. The following exist today:

* **Server and client, on the official TypeScript SDK.** [typescript-sdk#3209](https://github.com/modelcontextprotocol/typescript-sdk/pull/3209) implements the extension on both the server and the client, with all three delivery modes (poll, push and webhook), under experimental `ext/events` subpaths. It is in review.
* **Server, on the official Python SDK.** [`mcp-webhook-events`](https://github.com/s1980amber-commits/mcp-webhook-events) adds `events/list`, `events/subscribe` and signed webhook delivery on top of the Python SDK without forking it. A [field report](https://github.com/modelcontextprotocol/experimental-ext-triggers-events/issues/8) describes it interoperating end to end with a deployed third-party client over webhook delivery, including the verification handshake.
* **Conformance.** Conformance suites for this SEP are open for review: five server scenarios (discovery, poll, push, webhook subscription and webhook delivery) in [conformance#521](https://github.com/modelcontextprotocol/conformance/pull/521), and four client scenarios in [conformance#541](https://github.com/modelcontextprotocol/conformance/pull/541), which is stacked on #521. Each check quotes the requirement of this SEP that it grades.
* **Field report.** A report on stdio restart recovery is in the Working Group repository ([#6](https://github.com/modelcontextprotocol/experimental-ext-triggers-events/issues/6)).

## Open Questions

1. **How should the client SDK expose events to agent frameworks?** As injected context, as a special message type, or as a callback like a tool call? This is an SDK design question and not a protocol question, but guidance would be useful.

2. **Should resource subscriptions and `list_changed` notifications be re-expressed as events?** The existing `resourceSubscriptions` filter and `notifications/resources/updated` flow, and the `notifications/{tools,resources,prompts}/list_changed` family, are effectively a special-cased, push-only event channel. Folding them into this primitive would give them cursors, poll and webhook delivery, and replay for free, and would remove a parallel mechanism from the specification. An example is a reserved `mcp.resource.updated` event type whose arguments are `{uri}`, with `mcp.{tools,resources,prompts}.list_changed` event types. The cost is a migration path for existing clients, and the question of whether the protocol should reserve an `mcp.*` event-name prefix at all.

3. **Can a single subscription span several event names with one cursor?** *(Wire-breaking if adopted.)* Several upstreams expose one ordered change feed that yields several event types. A Kubernetes watch on a namespace produces pod, deployment and event objects, a Kafka consumer on one topic yields heterogeneous message kinds, and a Slack Socket Mode connection delivers messages and reactions. Under the current model, a client that wants both `k8s.pod_phase_changed` and `k8s.oom_killed` opens two subscriptions with two cursors, and the server runs two parallel watches against the same API server. The options are: (a) keep subscriptions per event name and let the server SDK coalesce upstream connections internally, with no protocol change but more SDK complexity; (b) allow a subscription's `name` to be an array, so that one cursor covers a set of event types, which is a protocol change with a simpler server and a client that has to demultiplex; (c) introduce an event-group concept at registration time. A TypeScript SDK stress test hit this with both Slack and Kubernetes.

4. **Should MCP task state changes be exposed as events?** Clients currently learn of task state transitions by polling `tasks/get`, or through `notifications/tasks` on a live `subscriptions/listen` stream. A reserved `mcp.task.updated` event type (arguments `{taskId}`, payload `{status, progress?, result?}`) would let a client that started a task and disconnected receive the completion by poll or webhook. This serves "kick off a long job, close the laptop, get notified when done". The considerations are the same as in question 2: a reserved `mcp.*` prefix, a migration path, and whether one mechanism subsuming another is worth the coupling. A draft is in [experimental-ext-triggers-events#2](https://github.com/modelcontextprotocol/experimental-ext-triggers-events/pull/2).

5. **Should the error codes be new allocations, or `InvalidParams` with typed `data`?** This SEP requests five general-purpose codes. The core protocol has moved the other way for one case: resource-not-found (`-32002`) was replaced by `-32602`, and the Tasks extension uses `-32602` for an unknown task ID. The codes here also travel inside `terminated` signals, where the client branches on them (`NotFound` and `Unsupported` mean rediscover and resubscribe, `Forbidden` means stop), which is the argument for keeping them distinct.

6. **Should stream liveness move to the core protocol?** Telling a quiet stream from a dead one is a transport concern that `subscriptions/listen` and other long-lived requests share. If the core protocol defines a keepalive with interval negotiation, this extension would defer to it for liveness and keep `notifications/events/heartbeat` only to advance the cursor during quiet periods, which needs far less frequent messages.

## Appendix A: SDK Guidance (non-normative)

### Server SDK guidance

A server SDK should make implementing events as simple as implementing tools. The server author writes one function, which checks for changes since a cursor, and the SDK handles delivery mechanics for all three modes. The same check function backs every delivery mode. The SDK decides how to deliver based on what the client requested.

By default the server author does not declare which delivery modes an event type supports. The SDK infers them from the server's configuration and transport:

* **Poll** is backed by the check function when one is provided, and otherwise by the SDK's emit-fed ring buffer (see *Emit-only event types* below). The SDK SHOULD enable poll by default, so that it is available unless the author opts out.
* **Push** is available when the transport supports streaming (Streamable HTTP or stdio).
* **Webhook** is available when the server has `webhook_ttl` configured.

The SDK computes the `delivery` array in `events/list` responses from the above, minus any modes the author has explicitly disabled. Servers that call `server.emit()` for an event type additionally enable real-time push and webhook delivery without the SDK running an internal polling loop.

```python theme={null}
@server.event(
    name="email.received",
    description="New email arrives",
    input_schema={ ... },
    payload_schema={ ... },
)
async def check_email(context, arguments, cursor):
    """Called by the SDK for all delivery modes."""
    if cursor is None:
        # Bootstrap: return current position, no events
        current = await gmail.history().get_current_id()
        return EventResult(events=[], cursor=current)

    history = await gmail.history().list(startHistoryId=cursor)
    events = []
    for msg in history.messages:
        if matches_arguments(arguments, msg):
            data = {"messageId": msg.id, "from": msg.sender, ...}
            if arguments.get("redact_pii"):
                data = redact(data)
            events.append(Event(name="email.received", eventId=msg.id, data=data))
    return EventResult(events=events, cursor=history.historyId)
```

The SDK calls this function in different contexts depending on the delivery mode, but the server author does not need to distinguish between them.

**Poll mode.** The SDK calls the check function for the incoming `events/poll` request and returns the result. The server is stateless.

**Push mode.** The SDK supports two patterns:

* **Poll-driven push (default).** The SDK maintains an internal polling loop per push subscription, calls the check function periodically, and writes events to the stream. This is the simplest path for servers that wrap poll-only APIs, such as Gmail's history endpoint.
* **Direct emit.** Servers with true push sources (webhooks, WebSocket listeners, change streams) emit events directly with `server.emit()`. The SDK routes emitted events to all active push streams with matching subscriptions.

Push state is scoped to the lifetime of the `events/stream` request. When it closes, all loops and listeners stop.

**Webhook mode.** The SDK uses the same two patterns, poll-driven or direct emit, but POSTs events to the subscriber's callback URL with HMAC signatures in place of writing to a stream. The SDK holds webhook subscriptions with a TTL per subscription, granted within the server's configured cap. When the granted TTLs are short, in-memory state is sufficient and no external storage is required. If the server restarts, all webhook subscriptions are lost, and clients resubscribe on their next refresh cycle and pass their last persisted cursor. For event types backed by a durable upstream this resumes without gaps. Emit-only event types lose the events that occurred during the outage. This is the deliberate trade: a short TTL plus refresh substitutes for durable subscription storage. A server configured to grant long or no-expiry TTLs MUST instead persist subscriptions for the lifetime it grants, and SDKs SHOULD refuse a no-expiry cap unless the author has wired up durable storage.

```python theme={null}
# Short granted TTLs let the SDK keep subscription state in memory.
# Clients refresh before expiry, so nothing needs to survive a restart.
server = MCPServer(
    webhook_ttl=timedelta(minutes=30),  # cap on granted TTL; client suggestions are clamped to at most this
)
```

**Direct emit works across all modes.** When `server.emit()` is called, the SDK routes the event to all active subscriptions with a matching event name. The SDK supports two emit patterns:

* **Broadcast emit.** The server emits an event without specifying a subscription. The SDK fans out per active subscription for that event name, using two hooks that the author supplies:

  * `match(ctx, event, arguments) -> bool` decides whether the subscription receives the event. If it is absent, all subscriptions for that event name receive it.
  * `transform(ctx, event, arguments) -> event` shapes the payload for that subscription, for example to apply `redact_pii`, or to expand or thin the payload per a subscriber's `expand` argument. If it is absent, the event is delivered as emitted.

  `ctx` carries the subscription's principal and request metadata. Argument semantics are defined by the author (filters, globs, transforms), so the SDK cannot evaluate them generically. These hooks let the author own both filtering and shaping. The SDK applies the same hooks when an `events/poll` request reads from the emit-only ring buffer, so poll subscribers see the same filtering and shaping as push and webhook subscribers. This pattern fits upstream sources that deliver all events regardless of subscription arguments. An example is a PagerDuty webhook that fires for every incident: `match` filters by `severity`, and `transform` redacts fields per subscriber.

* **Targeted emit.** The server emits an event to a specific subscription by ID. This is appropriate when the server has set up an upstream listener per subscription and already knows which subscription the event belongs to.

```python theme={null}
@server.event(name="incident.created", ...)
class IncidentCreated:
    @staticmethod
    def match(ctx: Context, event: Event, arguments: dict) -> bool:
        sev = arguments.get("severity")
        return sev is None or event.data["severity"] == sev

    @staticmethod
    def transform(ctx: Context, event: Event, arguments: dict) -> Event:
        if arguments.get("redact_pii"):
            return event.replace(data={**event.data, "reporter": None})
        return event

# Broadcast emit: the SDK calls match and then transform per active subscription.
async def on_pagerduty_webhook(payload):
    server.emit(Event(
        name="incident.created",
        data={"incidentId": payload["id"], "severity": payload["severity"], ...}
    ))

# Targeted emit: the server already knows the subscription.
async def on_slack_message(subscription_id, message):
    server.emit(Event(
        name="slack.message",
        data={"text": message.text, "channel": message.channel, ...}
    ), subscription_id=subscription_id)
```

**Emit-only event types.** Many upstream sources are push-only and have no cursor-addressable change feed. The server author receives upstream events by webhook, WebSocket, message bus or similar, and has no meaningful check function to write. For these event types the author declares the event with `emit_only=True` and omits the check function:

```python theme={null}
@server.event(
    name="incident.created",
    description="Fires when a new PagerDuty incident is created",
    emit_only=True,  # no check function; poll is served from the SDK ring buffer
    input_schema={ ... },
    payload_schema={ ... },
)
class IncidentCreated:
    pass

async def on_pagerduty_webhook(payload):
    server.emit(Event(name="incident.created", data={...}))
```

SDKs SHOULD provide an in-memory ring buffer that retains a bounded window of emitted events per event type, configurable by time, by count or by both. `events/poll` for an emit-only event type reads from this buffer. The cursor is a buffer-local sequence number and is scoped to the process. A server restart invalidates all cursors, and clients receive `truncated: true` with a fresh cursor. Events emitted during server downtime cannot be recovered. This matches the upstream's own guarantees for push-only sources, and keeps the author's implementation to a single `emit()` call per upstream event.

```python theme={null}
server = MCPServer(
    emit_buffer=EmitBuffer(
        max_age=timedelta(minutes=10),   # retain 10 minutes of events
        max_events=10_000,               # cap per event type
    ),
)
```

For servers that wrap upstreams that *do* offer a durable cursor (Gmail `historyId`, Kubernetes `resourceVersion`, Stripe `/v1/events`, a Kafka offset), authors SHOULD prefer a check function that queries the upstream directly. The MCP cursor is then the upstream cursor, and poll survives a server restart without gaps.

**Subscription lifecycle hooks.** For events where the upstream source has to be configured per subscription, such as "watch this Slack channel", the server needs to know when subscriptions are added and removed. The SDK provides lifecycle hooks:

```python theme={null}
@server.on_subscribe("slack.message")
async def on_subscribe(context, arguments, subscription_id):
    """Set up the upstream listener for this subscription's arguments."""
    await slack.join_channel(arguments["channel"])

@server.on_unsubscribe("slack.message")
async def on_unsubscribe(context, arguments, subscription_id):
    """Tear down the upstream listener."""
    await slack.leave_channel(arguments["channel"])
```

The SDK calls these hooks in all delivery modes. The server author writes the upstream setup and teardown logic once, and the SDK handles the delivery mechanics. Servers SHOULD enforce the subscription limit (`ResourceExhausted`) before they invoke `on_subscribe`, so that a rejected subscription never provisions upstream resources.

**Unsubscribe timing by mode.** Push and webhook have explicit end-of-life signals. Push fires `on_unsubscribe` when the stream closes, and webhook fires it when `events/unsubscribe` is called or the TTL lapses. Poll does not have one: the client simply stops calling `events/poll`, and the server never sees a goodbye. To prevent upstream resources that were provisioned for poll from leaking, the SDK treats poll subscriptions as leased. The lease is keyed on `(principal-or-null, eventName, canonicalHash(arguments))`. On unauthenticated servers, all callers share one lease per `(name, arguments)`. `on_subscribe` fires the first time a given key appears in a poll request, each later poll for that key renews the lease, and `on_unsubscribe` fires when the lease expires without renewal. The lease table is ephemeral SDK state and not protocol state. It is never persisted, and a server restart simply fires `on_subscribe` again on the next poll. The lease window is configurable in the SDK, and SHOULD default to a small multiple of the server's typical `nextPollMs`, so that a well-behaved client never lapses between polls:

```python theme={null}
server = MCPServer(
    poll_subscription_ttl=timedelta(minutes=5),
)
```

This lease tracking is soft state that the SDK maintains on the author's behalf. It does not survive a restart. On restart the next poll is "first sight" again and `on_subscribe` fires again, which is the correct behavior, because the upstream listener also needs to be established again. Server authors SHOULD write `on_subscribe` to be idempotent for this reason.

### Client SDK guidance

Event names and arguments are not known at code time. They are discovered at runtime through `events/list`, typically driven by the LLM. The client SDK provides a dynamic subscription API:

```python theme={null}
client = MCPClient(
    server_url="...",
    webhook=WebhookConfig(                              # optional, global
        url="https://proxy.example.com/hooks/client123",
        # The SDK generates a whsec_ secret per subscription; pass secret_provider=... to supply your own
    ),
)

# Subscribe dynamically (for example, driven by an LLM decision after events/list)
sub = await client.subscribe(
    name="email.received",
    arguments={"from": "*@anthropic.com", "redact_pii": True},
)

# Receive events
async for event in sub:
    # Called regardless of delivery mode (poll, push or webhook)
    details = await client.call_tool("get_email", {"id": event.data["messageId"]})
    # ... process the email

# Unsubscribe
await sub.cancel()
```

The SDK manages delivery mode selection, poll loops, push stream lifecycle, webhook refresh cycles, cursor tracking, deduplication by `eventId`, gap and `truncated` handling, and reconnection, all transparently.

#### Delivery mode selection

The SDK intersects the event type's advertised `delivery` list with the modes the client is configured to use, and picks in this order of preference:

1. **Webhook**, if the client has `WebhookConfig` set and the server lists it. It has low latency and does not tie up a persistent connection.
2. **Push**, if the transport supports streaming (stdio, or HTTP when webhook is not configured) and the server lists it. It has low latency but requires holding a connection open.
3. **Poll**, which needs no server state and no persistent connection.

If none of the modes the server lists for that event type is usable by this client, the SDK raises `NoCompatibleDeliveryMode`. The caller can override the choice per subscription:

```python theme={null}
# Force poll
sub = await client.subscribe("email.received", arguments={...}, delivery="poll")

# Force push (error if the server does not support it)
sub = await client.subscribe("email.received", arguments={...}, delivery="push")

# Force webhook (error if WebhookConfig is not set or the server does not support it)
sub = await client.subscribe("incident.created", arguments={...}, delivery="webhook")
```

#### How each mode works

**Poll mode.** The SDK runs a background loop per subscription that calls `events/poll` at the interval the server recommends, clamped to a configurable floor (default 1000 ms). Events are yielded to the subscription's async iterator. The caller does not implement or manage the polling loop.

**Push mode.** The SDK opens one `events/stream` per subscription and listens for notifications, routing them by `_meta["io.modelcontextprotocol/subscriptionId"]`. Adding a subscription opens a new stream, and removing one cancels its stream. On HTTP/1.1 each stream is a TCP connection, so SDKs SHOULD prefer HTTP/2 when many subscriptions are active.

**Webhook mode.** The SDK generates a `whsec_` secret, registers it (or its derivation input) with the gateway, and then calls `events/subscribe` with `delivery: {url, secret}`. The response provides the server-derived `id` for routing. The SDK runs a background refresh loop that calls `events/subscribe` again before `refreshBefore`. For a no-expiry grant, the loop drops to an occasional health-check cadence. The SDK monitors `deliveryStatus` on each refresh to detect delivery failures. The webhook receiver, which may be a forward proxy, accepts incoming POSTs, looks up the secret by `X-MCP-Subscription-Id`, verifies the Standard Webhooks signature, checks timestamp freshness, and routes events to the right subscription iterator. A `verification` envelope on a first subscribe names an `id` the receiver has not seen, so for that envelope it tries the registered secrets that have no `id` yet, echoes the challenge if one verifies, and binds the `id` to that secret. It does not pass the envelope on to the SDK. On `sub.cancel()`, the SDK calls `events/unsubscribe` for eager cleanup.

#### Delivering events to the model

When an event arrives, by any delivery mode, the client SDK surfaces it to the agent runtime. How this works depends on the agent framework. It might inject the event into the conversation context, trigger a new agent turn, or queue the event for processing. This extension does not prescribe it. It is an application-level concern.

## Appendix B: End-to-End Example, a GitHub MCP Server with Webhook Delivery

This walks one concrete topology from the upstream source to the agent's reaction, using webhook delivery through a forward proxy. The MCP server wraps the GitHub API. It receives pull request activity from GitHub through GitHub's native repository webhooks, which is the *upstream* channel and is outside this extension, and delivers it to a forward proxy through an MCP webhook (`events/subscribe`). The proxy buffers events and serves them to the client over poll or push. When an event arrives, the client SDK wakes the LLM agent.

```mermaid theme={null}
sequenceDiagram
    autonumber
    participant LLM as LLM Agent
    participant SDK as Client SDK
    participant Proxy as Forward Proxy<br/>(webhook endpoint)
    participant Server as GitHub MCP Server
    participant Redis as Redis<br/>(sub store, TTL)
    participant GH as GitHub.com<br/>(upstream)

    rect rgb(245,245,250)
        Note over SDK,Redis: Subscribe (webhook delivery)
        SDK->>Server: events/subscribe<br/>{name: "pull_request.opened", arguments: {repo: "acme/webapp"},<br/>delivery: {mode: "webhook", url: "https://proxy/.../hooks", secret: "whsec_..."}}
        Server->>Redis: SETEX sub:{derivedId} {ttl}<br/>{principal, name, arguments, url, secret}
        Server->>GH: ensure repo webhook registered<br/>(server-internal, idempotent)
        Server-->>SDK: {id, refreshBefore, cursor, truncated}
    end

    rect rgb(245,250,245)
        Note over GH,LLM: Event fires
        GH->>Server: POST /gh-webhook<br/>{action: "opened", pull_request: {...}}
        Server->>Redis: SCAN sub:* → match repo
        Redis-->>Server: [{id, url, secret}]
        Server->>Proxy: POST {eventId, name, timestamp, data: {number: 42, title, author, url}, cursor'}<br/>+ Standard Webhooks signature
        Proxy-->>Server: 200 OK
        Proxy--)SDK: deliver event<br/>(implementation-defined, e.g. poll/push)
        SDK->>LLM: invoke agent with event payload
    end

    rect rgb(250,245,245)
        Note over SDK,Redis: Keepalive
        SDK->>Server: events/subscribe (same key, refresh TTL)
        Server->>Redis: EXPIRE sub:{derivedId} {ttl}
        Server-->>SDK: {refreshBefore', cursor, deliveryStatus}
    end
    Note over Redis: no refresh → key expires,<br/>subscription gone
```

The Redis lane is illustrative and not normative. In-memory state with a TTL is sufficient for a single-process server. A horizontally scaled server, with several replicas behind a load balancer, needs *shared* state, so that any replica can match an incoming upstream event to subscriptions created on another replica. Redis with key TTL is the obvious fit, but any shared store with expiry works. The extension does not require this state to be *durable* when the granted TTLs are short, as in this example. If it is lost, clients create it again on their next refresh, and the client's persisted cursor covers the gap for event types backed by a durable upstream. A server that grants no-expiry subscriptions would need this state to be durable (see [Subscription TTL](#subscription-ttl)).

There are *two* webhook hops here, and they are unrelated. GitHub to the MCP server (step 5) is GitHub's native webhook product, configured on the server side and outside this extension. The MCP server to the forward proxy (step 8) is the MCP `events/subscribe` webhook defined above.

**Substituting other delivery modes.** Only the *Subscribe* and *Event fires* boxes change. The upstream leg, GitHub to the MCP server, is identical in all three modes.

* **Push.** Step 1 becomes `events/stream`. Drop the forward proxy lane and the Keepalive box. Steps 8 to 10 collapse into a single `notifications/events/event` from the server to the SDK (see [Push-Based Delivery](#push-based-delivery)).
* **Poll.** Drop step 1 and the forward proxy lane. The SDK loops `events/poll` with the subscription inline, and steps 8 to 10 become the poll response (see [Poll-Based Delivery](#poll-based-delivery)).